BetaJul 16, 2026

Approve 1Password sign-ins for Claude's browser tasks

In beta on Mac, Claude can now use logins stored in 1Password to finish browser tasks that need a sign-in, without seeing the password.

Product
Claude
Share
Claude desktop banner: Claude needs credentials to continue, with Connect 1Password

Claude can now sign in with your 1Password logins during browser tasks, so a task doesn't stall at a login screen.

When Claude reaches a login, 1Password shows which item Claude requested, and you approve, swap, or deny it with biometrics. 1Password fills the login or one-time code outside Claude's view, and access ends when the task does.

The integration is in beta in Claude Desktop on macOS, with Claude in Chrome, for Pro, Max, Team, and Enterprise plans. You'll also need to install and set up the required apps and extensions, and you connect 1Password in Settings > Connectors. On Team and Enterprise plans, an Owner or Primary Owner turns it on first.

Earlier updates

Jul 14, 2026
Jul 10, 2026
Jul 9, 2026
Jul 8, 2026
Jul 7, 2026
All updates