Admin API now returns Claude Academy enrollments

Through the Admin API, eligible Claude Enterprise organizations can now read their current members' Claude Academy enrollments, status, and completion dates for courses that count toward the organization.

Product
Claude
Department
IT and admins
Account type
Enterprise
Related links
Share
Diagram: Claude Academy enrollments flow through the read-only Admin API into your own systems

The Admin API now has a read-only endpoint, GET /v1/organizations/academy/enrollments, that lets your organization's own software read nearly the same enrollment records that people with analytics access can already see and download on Claude Academy's Org reports page. To start, your organization's primary owner creates an Admin API key with the new read:academy permission.

Generally available on Enterprise plans. The key doesn't expire and isn't tied to a person. That way, your systems can read these records without anyone signed in. Each record also shows when it last changed, which can tell you when someone started or withdrew from a course.

Earlier updates

Dec 19, 2026

Also shipped this week: December 14–18

Developers can now use the keyboard to select text and open links in Claude Code's fullscreen mode and bring back older messages in VS Code, and admins can set up company sign-in for Claude Code through their LLM gateway.

Dec 18, 2026
All updates