Dec 10, 2026

Accept artifact invites with your existing Claude account

You can now accept an artifact invite with your existing Claude account, even if it was sent to an email address you don't use with Claude.

Product
Claude
Feature
Artifacts
Account type
Individual
Share

If you're invited to an artifact at an email address you don't use with Claude, you can now accept with your existing Claude account. Just open the invite while signed in to that account. Before, you needed a Claude account with the invited address.

This works for invites to artifacts whose owner is on a Pro, Max, or Ultra plan. Company domain restrictions still apply.

Earlier updates

Dec 10, 2026
Dec 9, 2026
All updates