Access Transparency is now available

Eligible organizations can now request Access Transparency, which records an event when Anthropic personnel read retained Claude Messages API and Claude Code content.

Department
SecurityLegal
Account type
API
Share

Access Transparency adds an anthropic_access event to your Compliance API Activity Feed each time Anthropic personnel read your retained Messages API or Claude Code content, showing when, which department, and why.

Events arrive within 2 business days and cover access by people, not automated processing. Access Transparency is available to eligible customers on the Claude API and Claude Platform on AWS, and your Anthropic account representative can set up a request.

Earlier updates

Jun 9, 2026
Jun 8, 2026
Jun 2, 2026
Jun 1, 2026
May 29, 2026
All updates