Dec 3, 2026

Add connectors from your terminal

On paid plans, you can now add a remote MCP server to your claude.ai account as a connector, right from your terminal in Claude Code.

Feature
Plugins
Surface
CLI
Department
Engineering
Related links
Share
On paid plans, you can now add a remote MCP server right from your terminal in Claude Code.

You can now add a remote MCP server to your claude.ai account as a connector by running claude mcp add --web with a name and the server's https:// address. Claude Code usually opens claude.ai in your browser, or prints a link, so you can finish there.

The connector lives on your account, so your Claude Code configuration stays the same, and it works in both claude.ai and Claude Code.

The --web option is available to people signed in with claude.ai on Pro, Max, Ultra, Team, and Enterprise plans, in eligible setups. On Team and Enterprise plans, you connect servers your organization has added, and Owners can add others.

Earlier updates

Dec 3, 2026
Dec 2, 2026
Dec 1, 2026
All updates