BetaJul 14, 2026

Manage Claude Enterprise members with the Admin API

List and look up members, change roles, send invites, and manage groups by API. In beta for all Enterprise orgs.

Product
Claude
Department
IT and admins
Account type
Enterprise
Share

IT can now onboard and offboard people from its own systems with the Admin API, in beta for every Claude Enterprise organization.

  • Members: list them, find one by email address, change a role, or remove someone
  • Invites: send and withdraw them
  • Groups: manage groups and who belongs to them
  • Custom roles: read them

Requests for groups and custom roles need the anthropic-beta: ce-user-management-2026-07-13 header. Requests for members and invites need no beta header.

Earlier updates

Jul 14, 2026
Jul 10, 2026
Jul 9, 2026
Jul 8, 2026
Jul 7, 2026
Jul 2, 2026
All updates