BetaAug 26, 2026

Manage your organization from the ant CLI or any SDK

The Admin API is now available in the ant CLI and the Python, TypeScript, C#, Go, Java, PHP, and Ruby SDKs.

Surface
CLI
Account type
API
Related links
Share

You can now manage your organization from the ant CLI or from the Python, TypeScript, C#, Go, Java, PHP, and Ruby SDKs, under client.beta.organization, instead of writing raw requests or working by hand in the Claude Console.

The Admin API there covers organization info, members, invites, workspaces, API keys, rate limits, service accounts, workload identity federation, and customer-managed encryption keys.

Usage and cost reports and the Claude Enterprise user-management and analytics endpoints remain curl-only for now.

Earlier updates

Aug 26, 2026
Aug 25, 2026
Aug 24, 2026
Aug 21, 2026
All updates