BetaDec 9, 2026

Manage connector requests through the APIs

In beta, admins on Enterprise plans can now manage connector requests and list their organization's connectors with the Admin API.

Product
Claude
Account type
Enterprise
Related links
Share

You can now use the Admin API to list your organization's connectors and connector requests, including who asked for each one. You can also approve or deny a request, and choose whether a denial also blocks the connector. Reads accept the read:connectors, read:org_audit, or read:compliance_org_data scope, and writes need write:connector_requests.

You can also set and remove blocks, and every change you make through the API is recorded on the compliance activity feed.

The connector endpoints are in beta on Enterprise plans. HIPAA organizations aren't included.

Earlier updates

Dec 9, 2026
Dec 8, 2026
All updates