Oct 22, 2026

Agent Skills moves to the Agentic AI Foundation

We donated the open standard to the foundation under the Linux Foundation.

Feature
Plugins
Department
Engineering
Related links
Share

We've donated Agent Skills, the open standard that gives agents specialized knowledge and workflows, to the Agentic AI Foundation under the Linux Foundation, the same home as the Model Context Protocol. A skill you write for one agent isn't tied to one vendor.

A skill is a folder with a SKILL.md file that teaches an agent a task, along with any scripts or reference material it needs.

Earlier updates

Oct 22, 2026
Oct 21, 2026
Oct 20, 2026
All updates