Dec 19, 2026

Also shipped this week: December 14–18

Developers can now use the keyboard to select text and open links in Claude Code's fullscreen mode and bring back older messages in VS Code, and admins can set up company sign-in for Claude Code through their LLM gateway.

Product
Claude
Share

For developers

  • Select text and open links in fullscreen mode. In Claude Code's fullscreen mode, press Shift+Left at an empty prompt to get a cursor you can select text from, and press Ctrl+] to open the link under it.
  • Add a note to a permission prompt. In Claude Code's screen reader mode, you can now add a note when you answer a permission prompt: select an option, then press Tab.
  • Copy your session to Claude Desktop. If you sign in to Claude Code with an API key or a Console account, you can now type /desktop to copy your session to Claude Desktop, and it asks before it copies anything.
  • Bring back older messages in VS Code. In Claude Code for VS Code, you can now bring back earlier messages with Show older messages when you reopen a compacted session or work in a very long one.
  • Find missing sessions in Claude Desktop. In Claude Desktop, you can now use Find missing sessions on the page that lists all your Code sessions to bring back sessions on this computer that disappeared from the list.
  • Move an SSH or WSL session to another folder. In Claude Desktop, you can now move an SSH or WSL (Windows Subsystem for Linux) session that has no worktree to another folder with Change folder… or /cd.
  • Review a branch and its stack in one run. In Claude Code, you can now run /code-review --stack to review a branch and the branches it's stacked on in one run, with findings grouped by branch, and with --comment, each finding goes to its own branch's pull request.
  • See each repository in its own tab. In Claude Code, /diff now has a tab for each of your session's repositories, such as one added with /add-dir, and works in sessions started in a folder that holds several repositories.
  • Set effort in a Slack thread. With Claude Tag in Slack, you can now mention Claude with !effort and a level, such as !effort xhigh, to set how hard Claude works in that thread.

For admins

  • Let people sign in through your identity provider. If your organization runs Claude Code through its own LLM gateway, you can now set up company sign-in through device management, and people sign in through your identity provider with no apiKeyHelper script.
  • Keep new sessions in shared cloud environments. On Team and Enterprise plans, Owners can now turn off personal cloud environments in Claude Code on the web, so members can start new sessions only in environments shared with the organization.
  • Move people to a vetted copy of a plugin. With the pluginRedirects managed setting in Claude Code, you can now move people from a plugin to a vetted copy in a marketplace your organization manages, keeping its enabled state and non-secret options.

If your organization uses Claude Desktop on third-party (3P), where Claude runs through a provider you choose, like Amazon Bedrock, you can also:

  • Let sign-in continue in the browser. When people sign in with Microsoft Entra ID through their operating system's account broker, to your LLM gateway or your proxy for Amazon Bedrock, you can now have sign-in continue in the browser if that broker is missing or fails.

Earlier updates

Dec 18, 2026
All updates