Dec 12, 2026

Also shipped this week: December 7–11

Developers can now pick up where they left off in Claude Code, and admins get new controls for Claude Code and Claude Desktop on third-party (3P).

Product
Claude
Share

For developers

  • Get back a conversation you cleared. If you clear a coding conversation in the Claude desktop app by mistake, you can now undo it, even after restarting the app.
  • Resume a stopped workflow. Workflows let Claude Code split a big job across many agents. If one fails or you stop it, you can now press p in /workflows to pick it back up instead of starting over.

For admins

  • Decide what runs outside the sandbox. Claude Code's sandbox limits which files and websites Claude's commands can reach. You can now keep people from adding to the list of commands that run outside the sandbox.

If your organization uses Claude Desktop on third-party (3P), where Claude runs through a provider you choose, like Amazon Bedrock, you can also:

  • Turn off "Always allow" for changes in other apps. Connectors let Claude work in other apps, and "Always allow" lets it act there without asking. In chats and Cowork, you can stop people from choosing it for actions that could change something.
  • Let Microsoft 365 files through your firewall. The firewall allowlist in the Setup window now includes the hosts the Microsoft 365 connector gets file content from. Export the allowlist again and add the new entries to your firewall or proxy rules.
  • Keep connector sign-in working. Since December 4, the headers you set for managed connectors go only to each connector's own address. If a connector's sign-in page sits at another address and needs those headers, move it to the connector's address or exempt it at your gateway.
  • Turn off live artifacts. These are interactive pages Claude saves on people's computers. If your organization doesn't want them there, you can stop Claude from making them.

Earlier updates

Dec 11, 2026
Dec 10, 2026
Dec 9, 2026
All updates