BetaMay 7, 2026

Claude Enterprise Analytics API now reports cost

Admins of Claude Enterprise organizations on consumption plans can now pull token usage and USD cost through four new Analytics API endpoints, in public beta.

Product
Claude
Account type
Enterprise
Share

The Claude Enterprise Analytics API now returns token usage and USD cost, so you can track spend beyond dashboards, CSV exports, and the monthly bill. Send the data to chargeback, your own BI tools, or invoice reconciliation.

user_usage_report and user_cost_report show tokens and cost by user, while usage_report and cost_report show totals over time. The endpoints are in beta for Claude Enterprise organizations on consumption plans. For seat-based plans, cost data only covers extra usage.

To start, the Primary Owner turns on access at claude.ai/admin-settings/api-access and creates a key with the read:analytics scope.

Earlier updates

May 7, 2026
May 6, 2026
May 5, 2026
May 4, 2026
Apr 30, 2026
Apr 28, 2026
Apr 23, 2026
All updates