Nov 20, 2026

Claude Enterprise Analytics API changes session counting

The Claude Enterprise Analytics API now counts a chat in Chat and Cowork unified as a session on each UTC day that Claude successfully runs a Bash command or creates or edits a file in that chat, and the change is rolling out gradually.

Product
Claude
Department
IT and admins
Account type
Enterprise
Related links
Share

The Claude Enterprise Analytics API now counts a chat as a session in Chat and Cowork unified from the first time each UTC day that Claude successfully runs a Bash command or creates or edits a file in that chat, until that day ends.

Under the old rule, a chat counted as a session after it moved into a Cowork cloud sandbox where Claude runs code, including on later days.

The change reaches chats gradually, and existing chats can switch later than new ones, with each chat keeping the old rule until it switches. Earlier activity isn't recounted, and the API doesn't say which rule counted a chat.

Session and message counts can rise or fall, the chat count in user activity can rise, and other counts can change. The API can also leave out some spend for skills Anthropic didn't make, so some skill spend figures it reports can be lower. Check the release note for each field that changes.

Earlier updates

Nov 20, 2026
Nov 19, 2026
Nov 18, 2026
All updates