Analytics Chat is now generally available

On the Enterprise plan, you can now ask Claude plain-language questions about your organization's usage and get back a chart, table, or stat card.

Product
Claude
Department
IT and admins
Account type
Enterprise
Share
Analytics chat, picked in the Analytics sidebar, answers which groups are most active

You can now ask Claude about your organization's usage in Analytics Chat instead of clicking through dashboard tabs or exporting data.

Ask about adoption, spend, seats, connectors, or skills, and Claude replies with a chart, table, or stat card plus a short written summary. Follow-up questions keep the context, so you can drill in without starting over.

Analytics Chat is generally available on the Enterprise plan, on the Analytics page in Claude, and it's on by default. If you can see the All activity view under Analytics, you have access. To start, select Analytics in the left sidebar, then the Analytics Chat tab.

Earlier updates

Apr 23, 2026