Sep 3, 2026

Manage agents as code with ant apply

Describe agents, environments, skills, memory stores, and deployments in files, run ant apply, and approve the plan.

Surface
CLI
Department
Engineering
Account type
API
Share

Your agents can now change through the same review as your code. Version 1.30.0 of the ant CLI adds ant apply: describe agents, environments, skills, memory stores, and deployments in files in your repository, run the command, and approve the plan it prints.

Commit the claude-lock.json lockfile it writes so later runs, on your machine or in CI, update the same resources instead of creating new ones.

Earlier updates

Sep 2, 2026
Sep 1, 2026
Aug 28, 2026
All updates