Set an expiration date on API keys

When you create an API key or Admin API key in the Claude Console, pick a preset expiration, a custom duration, or Never.

Account type
API
Share
Claude Console API keys table with an Expires column: two keys dated, one with no expiry

You can now give an API key or an Admin API key an end date, which limits the damage if it leaks.

When you create an API key in the Claude Console, choose an expiration: a preset (3 hours, 1 day, 7 days, or 30 days), a custom duration, or Never.

If your organization has a maximum expiration policy, the Console limits presets and custom durations to the policy maximum, and Never is unavailable. Anthropic emails the key's creator as the expiration approaches. Keys with a lifetime shorter than 7 days expire without a warning email.

Keys you already have don't change. To check a key's expiration by API, read expires_at in the Admin API.

Earlier updates

Jul 7, 2026
Jul 2, 2026
Jul 1, 2026
Jun 30, 2026
All updates