Dec 16, 2026

Console API keys can now only view and test telemetry destinations

To add, change, or delete a telemetry destination, you now use the Console, an admin sign-in to the ant CLI, or a service account's admin token instead of a Console API key.

Department
IT and admins
Account type
API
Share
Table of who can view, test, or change telemetry destinations: API key or admin role

API keys, including Admin API keys, can view and test telemetry destinations but can’t change them. To add, change or delete one, use OpenTelemetry settings in the Console, run ant auth login --admin --profile otel-setup as an admin, or use a service account’s org:admin token.

Earlier updates

Dec 16, 2026
Dec 15, 2026
All updates