Jun 26, 2026

Higher API rate limits and three simpler usage tiers

Claude Sonnet and Haiku limits now match Claude Opus at every tier, and the usage tiers are now Start, Build, and Scale.

Department
Engineering
Account type
API
Share

Claude API rate limits are higher, and at every usage tier Claude Sonnet and Claude Haiku get the same limits as Claude Opus. There are also fewer tiers to keep track of: Start, Build, and Scale.

Most organizations move to a higher tier, and nobody ends up with lower limits than before. You don't need to do anything, and you can check your tier and current limits in the Claude Console.

Earlier updates

Jun 25, 2026
Jun 23, 2026
Jun 22, 2026
Jun 18, 2026
Jun 17, 2026
Jun 15, 2026
All updates