API version 2026-10-21 and new major SDK versions

New SDK and CLI majors send the new API version by default, carry breaking changes, and move to Apache 2.0.

Surface
CLI
Department
Engineering
Account type
API
Share

API version 2026-10-21 is out, and a migration guide walks you through the upgrade.

The new major versions of the client SDKs and the ant CLI send it by default:

  • Python SDK 2.0.0
  • TypeScript SDK 1.0.0
  • C# SDK 13.0.0
  • Go SDK 2.0.0
  • Java SDK 3.0.0
  • PHP SDK 1.0.0
  • Ruby SDK 2.0.0
  • ant CLI 2.0.0

Two more things change with these releases, whichever API version you send: they carry breaking changes of their own, and their license moves from MIT to Apache 2.0.

Earlier updates

Oct 21, 2026
Oct 20, 2026
Oct 19, 2026
All updates