Artifacts for organizations with Claude Code Zero Data Retention

If your organization has Zero Data Retention (ZDR) for Claude Code, an Owner can now turn on artifacts in chat and Claude Cowork on desktop.

Product
Claude
Surface
Desktop
Department
IT and admins
Account type
Enterprise
Share

Claude Enterprise organizations with ZDR for Claude Code can now use artifacts, which weren't available to them before. Most artifact types work, but Claude Docs doesn't, and artifacts aren't available in Claude Code itself.

Artifacts stay off until an Owner turns them on in Organization settings > Artifacts. ZDR doesn't cover artifacts, so check that they fit your data policies first.

Earlier updates

Nov 10, 2026
Nov 9, 2026
All updates