Claude for Legal gets a gallery of artifacts

Interactive tools for specific legal tasks, each opening with an example you can adapt with your own data and connectors.

Product
Claude
Feature
Artifacts
Department
Legal
Share

Claude for Legal now has a gallery of artifacts, interactive tools such as trackers and dashboards, for specific legal tasks: Cite check, Jurisdiction survey matrix, Matter board, Playbook deviation board, Regulatory horizon scan, and Tabular review.

Each opens with an example, so you can see how the work comes together before adding your own data and connectors, and each answer or output links to its source.

Legal tech companies and law firms have built artifacts for it too, including Harvey Intake, and the gallery also holds nine access-to-justice artifacts, five of them built by nonprofit and public interest organizations.

Earlier updates

Oct 28, 2026
Oct 27, 2026
Oct 26, 2026
All updates