BetaNov 30, 2026

Ask Claude from inside an artifact, now in beta

You can now ask Claude for changes without leaving an artifact, in a beta rolling out to some Pro, Max, and Ultra accounts.

Product
Claude
Feature
Artifacts
Account type
Individual
Related links
Share

You can now ask Claude to change an artifact from inside it, so small tweaks no longer mean switching back to the chat. Select the Claude icon in the corner of an eligible artifact you can edit and type what you'd like changed. Each edit saves as a new version you can reverse with Undo.

The beta is rolling out to some Pro, Max, and Ultra accounts on Claude on the web, Claude Desktop, and mobile browsers. Requests use your plan's usage limits as soon as you start typing.

Earlier updates

Nov 30, 2026
Nov 24, 2026
All updates