Async tools now keep Claude working

Your app can now tell Claude a tool is still running and send the result later, so Claude can keep working while it waits.

Department
Engineering
Account type
API
Share
Code cards: a tool_result marked status running, then Claude's next tool call in the response

Claude can now keep working while it waits for tools, instead of stopping for each one. On the Messages API, when Claude calls a tool you define, your app can reply with a tool result marked "status": "running", then send the final result in a later message.

On the Messages API, add the wait_20261101 tool to tools, so Claude can wait when it has nothing else to do.

Async tools are generally available on the Messages API, and in public beta on Claude Managed Agents, with Claude Opus 4.8 and newer models. They aren't available in batch requests, or to some organizations and platforms.

Earlier updates

Dec 8, 2026
Dec 7, 2026
Dec 4, 2026
Dec 3, 2026
All updates