DeprecatedDec 18, 2026

Auto mode changes on February 16, 2027

Update your Claude products and check any gateway you use before February 16, 2027, to keep using auto mode.

Share

Starting February 16, 2027, auto mode will require server-side safety checks, and client-side checks will stop working. To keep using auto mode:

  • Claude products: Update to Claude Code 2.1.345 or later and Claude Desktop 19.9903.1 or later.
  • Gateways: If you use an LLM gateway or proxy, make sure it passes requests and responses through unchanged and routes them to a Claude model. See the gateway guide.
  • Scripts and CI: Update Claude Code anywhere you run claude -p. Use Agent SDK 0.3.345 or later for TypeScript, or 0.2.192 or later for Python. For GitHub Actions, use @v1, or v1.0.298 or later.
  • Self-hosted runners: Update to Claude Code 2.1.345 or later, and remove CLAUDE_CODE_AUTO_MODE_SERVER=0 so that actions aren't blocked. See the runner guide.

Otherwise, you may lose access to auto mode, and scripts, CI jobs, and runners may fail, in some cases without a clear error.

From February 16, settings that turn off server-side checks, such as CLAUDE_CODE_AUTO_MODE_SERVER=0, will no longer apply in Claude Code 2.1.345 or later. On self-hosted runners, you still need to remove them.

Earlier updates

Dec 18, 2026
Dec 17, 2026
All updates