BetaDec 9, 2026

Auto mode for custom tools

Custom tools on Claude Managed Agents can now take any permission policy, auto included, in beta.

Account type
API
Related links
Share
Code card of a custom tool definition with its permission policy set to auto

Custom tools in Claude Managed Agents now support the auto permission policy. In auto mode, the server checks each tool call: it allows calls it judges safe, denies ones it judges high-risk, and asks you when it can't tell. To turn it on, set permission_policy to {"type": "auto"} in the tool's definition.

Your app still runs the tool, so check evaluated_permission on each agent.custom_tool_use event first. Run the call on allow, ask for approval on ask, and skip it on deny. The latest SDKs' tool runners and environment workers check this for you. Older ones can run denied calls, so update first.

Auto mode for custom tools is in beta for Claude Managed Agents on the Claude API, Claude Platform on AWS, and Claude Models on Google Cloud (Anthropic managed). Custom tools default to always_allow.

Earlier updates

Dec 9, 2026
Dec 8, 2026
All updates