/auto-mode-setup is now supported on Amazon Bedrock, Google Cloud, and Microsoft Foundry

The guided setup that teaches auto mode about your environment now works on Amazon Bedrock, Google Cloud, and Microsoft Foundry.

Department
Engineering
Account type
API
Related links
Share
Terminals on Vertex, Foundry and Bedrock running /auto-mode-setup and its proposed setup

/auto-mode-setup now works in sessions on Amazon Bedrock, Google Cloud, and Microsoft Foundry, behind the Claude apps gateway, and with telemetry turned off.

It's a guided setup that teaches auto mode about your environment: it reads your project and your recent sessions in it, then drafts the autoMode.environment entries that tell the classifier which repos, buckets, and domains you trust.

Accept the draft and Claude Code writes it to ~/.claude/settings.json, which saves writing those entries by hand.

Earlier updates

Oct 15, 2026
Oct 14, 2026
Oct 9, 2026
All updates