BetaDec 14, 2026

Model router now available in beta

Admins at eligible Claude Enterprise organizations can now turn on Auto, a model router in beta that picks the model and effort level for each new chat in the unified Claude experience.

Product
Claude
Department
IT and admins
Related links
Share
Auto routing data analysis to Opus, documents to Sonnet, and short summaries to Haiku

Claude Enterprise admins can now turn on a model router for the unified Claude experience in Organization settings > Models. With Auto selected in the model picker, the router chooses Claude Haiku 5.5, Claude Sonnet 5.5, or Claude Opus 5.5 and an effort level based on the first message of each new chat. Members can still switch models at any time.

Turning on Auto makes it the default for the whole organization or chosen custom roles, and overrides any model and effort limits on Haiku 5.5, Sonnet 5.5, and Opus 5.5 in the unified Claude experience. Each chat is billed at the standard rate for the model Auto picks, so the effect on cost varies by organization.

Not every organization is eligible. Learn more in the Help Center.

Earlier updates

Dec 13, 2026
Dec 12, 2026
Dec 11, 2026
Dec 10, 2026
All updates