MCP tools start background tasks

With a connector that supports tasks, an MCP tool call can now start a background task in new chats in the unified Claude experience and in Claude Code on the web, and Claude picks up the result when it's ready.

Feature
Plugins
Department
Engineering
Related links
Share
Claude hands a long-running job to an MCP server, keeps working, and gets the result back

With a connector that supports tasks, an MCP tool call can now start a long-running task in the background in new chats in the unified Claude experience and in Claude Code on the web, and Claude picks up the result when the task is ready.

Background tasks are generally available on Pro, Max, and Ultra plans and are rolling out to Team and Enterprise organizations. For now, they don't work in some places, including project threads, incognito chats, and Claude Code's cloud scheduled tasks.

Earlier updates

Nov 24, 2026
Nov 23, 2026
Nov 20, 2026
All updates