Dec 21, 2026

Better time estimates in Claude Opus 5.6 and Claude Sonnet 5.6

Claude Opus 5.6 and Claude Sonnet 5.6 now give more realistic estimates of how long their own work will take.

Department
Engineering
Account type
API
Share

The API now adds a short note to the system prompt that tells Claude Opus 5.6 and Claude Sonnet 5.6 about how fast they write, so their estimates of how long their own work will take are closer to the actual time.

It's on for the Claude API and cloud platforms.

Earlier updates

Dec 21, 2026
Dec 19, 2026

Also shipped this week: December 14–18

Developers can now use the keyboard to select text and open links in Claude Code's fullscreen mode and bring back older messages in VS Code, and admins can set up company sign-in for Claude Code through their LLM gateway.

All updates