BetaNov 18, 2026

Block files and email from Claude by sensitivity label

In a public beta rolling out on Enterprise plans, your organization can now pick Microsoft Purview sensitivity labels, and Claude won't read the content of Microsoft 365 files and email that carry them, on a best-effort basis.

Product
Claude
Account type
Enterprise
Share
Org settings, Data and privacy selected, Purview sensitivity labels page with 4 blocked labels

Your organization can now pick Microsoft Purview sensitivity labels, and Claude won't read the content of Microsoft 365 files and email that carry them, on a best-effort basis. Each sublabel must be picked on its own, because blocking a parent label doesn't block its sublabels.

The public beta is rolling out gradually on Enterprise plans, so some organizations will get it later, and some, including those with HIPAA-ready configurations, can't use it.

Label blocking relies on the labels that Microsoft and the document report, so content that is unlabeled or mislabeled may not be blocked. It supplements, and does not replace, your organization's own data protection controls.

The block works in the Microsoft 365 connector, and in Claude for Word, Excel, PowerPoint, and Outlook when members sign in with an account in your Claude organization. Third-party platform setups have their own settings. If an add-in can't load your organization's list, Claude may read blocked content until it loads.

The block doesn't cover Teams messages, calendar events, transcripts, or SharePoint pages, and file listings and search can still show a blocked file's name, or a blocked email's subject, sender, and date.

The connector checks only Word, Excel, PowerPoint, PDF, and MP4 files. Blocked labels apply to everyone who uses the connector with an account from your Microsoft tenant, including people outside your Claude organization.

Claude for Outlook can't check labels on messages in shared and delegated mailboxes. Files uploaded to Claude and files read locally in Claude Cowork aren't checked for labels.

An Owner turns it on in claude.ai under Organization settings > Data and privacy > Blocked sensitivity labels, by connecting a Microsoft tenant and adding labels. The person connecting needs one of the Microsoft admin roles in the Help Center article. Blocking in the add-ins starts after people close and reopen them. Microsoft's label guide covers how labels work.

Earlier updates

Nov 18, 2026
Nov 17, 2026
Nov 16, 2026
Nov 13, 2026
Nov 12, 2026
All updates