Dec 7, 2026

Bringing QuickBooks Financial Platform into Claude

Switch to the new Intuit QuickBooks plugin to catch up on your books in Claude, since the older QuickBooks connector stops working in January 2027.

Product
Claude
Feature
Plugins
Related links
Share

You can keep using QuickBooks in Claude by switching to the new Intuit QuickBooks plugin, which replaces the older connector as it retires and lets you catch up on your books by categorizing transactions, matching them with invoices and bills, and reconciling your accounts with your bank statements.

To switch, add it from Plugins and connect your Intuit account. With the new plugin, you can also manage bills, see which customers owe you money, check whether you can cover payroll, and pull your profit and loss or cash flow.

The new Intuit QuickBooks plugin is available in the US on every Claude plan, on web and desktop. Accountants can add Intuit Accountant Suite, a separate plugin in beta in the US, from Plugins.

The older Intuit QuickBooks connector leaves Claude Marketplace on December 22, 2026, and stops working in January 2027.

Until it stops working, you can still use it to send invoices, estimates, and payment links, and get reports, bills, customers, payroll, and loan details. Once you've switched, move your automations and skills over and disconnect the older connector.

Earlier updates

Dec 7, 2026
Dec 4, 2026
Dec 3, 2026
Dec 2, 2026
All updates