Your agent can now read and act in a browser your app hosts

A client toolset lets your agent read and act in a browser your application hosts.

Department
Engineering
Account type
API
Share

If your agent only needs the web, browser_toolset_20260801 now lets it read a page directly instead of working from pictures of a whole desktop.

This client toolset works inside the viewport of a browser your application hosts, reading the accessibility tree, elements, forms, and tabs, and adding element references, form input, tab management, download reporting, and opt-in file upload on top of screenshot-and-click control.

Anthropic doesn't run the browser actions, so the browser stays in your environment.

Earlier updates

Aug 19, 2026
Aug 18, 2026
Aug 13, 2026
Aug 12, 2026
Aug 11, 2026
Aug 10, 2026
All updates