
To start, type /buddy in Claude Code.
Now hatching on Pro, Max, and Ultra accounts through Jan 3.

To start, type /buddy in Claude Code.
Salesforce in Claude is now generally available on Team and Enterprise plans, with new skills for Marketing, Revenue Cloud, and B2B Commerce.

SSH sessions in Claude Desktop's Code tab are now generally available, so you can run Claude Code on a remote machine you manage.
We’re testing a way for Claude Code to react to events from MCP servers, and we’d like your feedback.
You can now go from an idea to a design in the same Claude conversation, so we closed the separate site at claude.ai/design on December 14, 2026.
Home puts next steps for your organization on one page.
Claude Enterprise admins can now manage their organization's plugins from their own tools and release pipelines with the generally available Plugins API.
You can now move your own chats into your private projects, in beta on Pro, Max, and Ultra plans.
In the Claude app for iPhone, iPad, and Android, you can now ask Claude for a personal Home Screen widget, in beta on Pro, Max, and Ultra plans.
