BetaMay 13, 2026

Cache diagnostics tells you why a prompt cache missed

A new public beta reports where your prompt diverged from the previous turn, so a cache miss is no longer a guess.

Department
Engineering
Account type
API
Share

When a request misses the prompt cache, you can now ask why.

Pass diagnostics.previous_message_id on a Messages request and the API reports a cache_miss_reason that shows whether the model, system prompt, tools, or messages changed from the previous turn. It also reports how many tokens missed the cache, so finding the cause in a long prompt isn't guesswork.

It's in public beta. Send the cache-diagnosis-2026-04-07 header.

Earlier updates

May 12, 2026
May 11, 2026
May 7, 2026
May 6, 2026
All updates