Cache diagnostics is now out of beta

See why a prompt cache missed, now out of beta on the Claude API.

Department
Engineering
Account type
API
Share

Cache diagnostics is now out of beta on the Claude API. It compares consecutive requests and finds where the prompt prefix diverged, so you can see why a cache missed instead of guessing what changed in a long prompt.

Include the diagnostics object on a Messages request to opt in, and send it on every turn, with previous_message_id set to null on the first, since a fingerprint is stored only for requests that include it.

Those responses always include the field, null when the request didn't include the object.

Earlier updates

Sep 23, 2026
Sep 22, 2026
Sep 18, 2026
Sep 17, 2026
All updates