Quiz, translation, and link cards on mobile

The Claude apps for iPhone and Android can now answer with quiz, translation, and link cards, like those on claude.ai.

Product
Claude
Surface
Mobile
Share
Claude iPhone app with a quiz card: the wrong pick in red, the right answer, Oxygen, in green

The Claude apps for iPhone and Android can now show quiz, translation, and link cards, as on the web. The cards are rolling out.

Generally available on Free, Pro, Max, and Team plans in the latest app version. On Team, admins can turn the cards off with the same setting as on the web.

A link card loads only the site's icon, not the page or its image, and Claude writes its title and text, as on the web. Tapping a link card asks before it opens the link outside the app, and on Android, a site you chose to remember opens without asking.

Earlier updates

Nov 24, 2026
Nov 23, 2026
All updates