BetaNov 5, 2026

Centralized management is now available in beta

Centralized management at admin.claude.com runs single sign-on, SCIM, domains, and groups from the parent organization, in beta.

Product
Claude
Department
IT and admins
Account type
EnterpriseAPI
Related links
Share
Parent organization Identity providers page with SSO and directory sync connected

Centralized management is now available in beta, giving your parent organization, which represents your company across its Claude Enterprise and Claude Platform organizations, its own admin console.

You manage single sign-on, directory sync (SCIM), domain verification, and groups there once, instead of in each organization. If your parent organization includes at least one Claude Enterprise organization, you can also create Compliance API keys that can read data across organizations.

The console adds two roles, parent organization owner and parent organization admin, and a company can connect more than one identity provider. Each organization keeps its own members, roles, settings, and organization-level security controls.

To start, an eligible admin of any organization under your parent goes to admin.claude.com and proposes the parent organization admins. Eligible admins of any remaining organizations approve.

Not every parent organization or organization is eligible yet, so check the setup guide before you start.

Earlier updates

Nov 5, 2026
Nov 4, 2026
Nov 3, 2026

Plugins auto-connect at Claude login

In beta, plugins an admin sets up now connect automatically on eligible plans when members with a matching email log in to Claude, if the plugin's MCP server accepts Claude as a trusted issuer, with no sign-in page or re-authorizing.

Nov 2, 2026
All updates