Centralized management is now generally available

Centralized management is out of beta and now generally available, with support for more than one identity provider per company.

Department
IT and admins
Account type
EnterpriseAPI
Related links
Share

Centralized management is now generally available on Enterprise plans on the web. To start, go to admin.claude.com and start setup.

Once your company enrolls, a parent organization sits above your Claude Enterprise and eligible Claude Platform organizations and manages their domains, single sign-on, directory sync (SCIM), and related security settings. Enrollment can't be undone.

Compliance API keys created at the parent can read data in every organization under it, and keys with the delete scope can also delete that data. Admins of individual organizations can no longer create keys that work across every organization, even if your company hasn't enrolled. Once it enrolls with a Claude Enterprise organization, a parent organization owner can create them, and admins of individual organizations can't turn a disabled key back on.

HIPAA-ready organizations can now enroll, with approval from their Primary Owner.

More than one identity provider per company is also now generally available, for parent organizations with a Claude Enterprise organization, or with only Claude Console organizations.

Earlier updates

Dec 8, 2026
Dec 7, 2026
Dec 4, 2026
Dec 3, 2026
Dec 2, 2026
All updates