Nov 20, 2026

Claude Code can now draw charts in the terminal

You can now ask Claude Code for a chart and see charts under metrics results from MCP servers, through easel, a new built-in mod.

Surface
CLI
Department
Engineering
Related links
Share
Claude Code terminal: a prompt asks for a chart and blue bars rank five regions, on sage green

You can now ask for a chart in Claude Code, and you'll also see charts under metrics results from Model Context Protocol (MCP) servers.

To start, ask Claude Code for a chart, and if you'd rather not see charts under MCP metrics results, turn them off in /config. The charts come from easel, a mod built into Claude Code.

Easel and the charts it draws are available in Claude Code 2.1.330 on Pro and Max plans and on eligible Team and Enterprise plans, on macOS and Linux.

Earlier updates

Nov 20, 2026
Nov 19, 2026
Nov 18, 2026
Nov 17, 2026
Nov 16, 2026
All updates