Dec 21, 2026

You can now choose a model and effort level in Claude Duet

Pick a model and effort level for Claude Duet on Pro, Max, and Ultra plans and, where your organization allows it, on Team plans.

Account type
IndividualTeam
Related links
Share
Claude Duet settings with Model set to Opus 5.6 and Effort set to Default, on green

You can now choose a model and an effort level for Claude Duet in Settings, and your choice applies to chat and tasks you start.

Choosing a model and effort level is available on Pro, Max, and Ultra plans and, when your organization's settings allow it, on Team plans. The models you see depend on your plan and your organization's settings.

Earlier updates

Dec 21, 2026
All updates