The Claude in Chrome side panel is now a Cowork session

Browser conversations are saved to your history, use your skills and connectors, and continue in the Claude apps.

Product
Claude
Share
Claude's Chrome side panel and desktop app showing the same invoice summary

Open the Claude in Chrome side panel and you're now in a Claude Cowork session. What you do there lands in your history, and your skills and connectors come along into the browser. You can start a task in a tab and finish it later in the Claude desktop, web, or mobile app.

The new side panel is available on Ultra, Max, and Team plans and is rolling out to Pro. Enterprise plans start with Claude in Chrome turned off. An admin can switch it on and restrict it to approved domains.

Earlier updates

Aug 11, 2026
Aug 10, 2026
Aug 7, 2026
Aug 6, 2026
Aug 5, 2026
All updates