Claude Academy is now available

Claude Academy is now generally available, bringing courses, tutorials, and completion badges for Claude and AI together in one place on the web.

Product
Claude
Share

Claude Academy is now generally available at academy.claude.com, so you can learn Claude and AI in one place. Before, courses ran on a separate course site, and other material was spread across claude.com and our docs. anthropic.com/learn now redirects to Claude Academy.

Anyone can browse courses and tutorials on the web without signing in. To track your progress and earn completion badges, select Sign in and use your Claude account.

Earlier updates

Aug 20, 2026
Aug 19, 2026
Aug 18, 2026
Aug 13, 2026
All updates