Claude API adds ramp limits

Ramp limits cap how fast your organization's token usage on a model can grow, and they're rolling out to Claude API organizations.

Department
Engineering
Account type
API
Related links
Share

The Claude API now enforces ramp limits, which cap how fast your usage of a model can grow. They're separate from your rate limits and rolling out to organizations. Cache reads don't count, and the Message Batches API isn't subject to ramp limits.

After a sharp jump in traffic, a request can return a 429 rate_limit_error even under your rate limits, with ramp_limit_exceeded in error.details.error_code on the Messages API. Wait the seconds in retry-after, keep traffic steady at the level where requests succeed, then raise traffic gradually.

Earlier updates

Nov 10, 2026
All updates