Manage Claude Code deployments on your cloud provider with the Claude apps gateway

The self-hosted Claude apps gateway adds SSO login, central policy, role-based access, and per-user cost tracking.

Department
IT and admins
Account type
API
Related links
Share
Claude apps gateway config with SSO sign-in and Google Cloud and Amazon Bedrock upstreams

The Claude apps gateway is now available as a self-hosted control plane for running Claude Code on Amazon Bedrock, Google Cloud, or Microsoft Foundry, with corporate SSO login, centrally enforced policy, role-based access, and per-user cost attribution.

The gateway replaces a cloud credential for every developer, settings pushed to every laptop, and separate tooling to see who spent what. It runs as a single stateless container on Linux, backed by a PostgreSQL database. Onboarding a developer means adding them to your identity provider, and offboarding means removing them.

Earlier updates

Jun 26, 2026
Jun 25, 2026
Jun 23, 2026
Jun 22, 2026
Jun 18, 2026
Jun 17, 2026
All updates