Claude auto-connect is now generally available

Once an admin turns on auto-connect, members with a matching account connect to supported apps on first use, with no sign-in screen.

Product
Claude
Department
IT and admins
Account type
TeamEnterprise
Share
Helpdesk auto-connect setup with Claude-issued chosen as the identity source

Claude auto-connect is now generally available on eligible Team and Enterprise plans. Members with an account in a connected app, matched by email, are connected the first time they use it, with no sign-in screen or consent step.

An admin can turn it on for each supported connector by choosing Claude as the identity source, with no identity provider or single sign-on needed in Claude, subject to each app's own requirements. Claude checks organization membership only, not SSO, MFA, or the connector's own sign-in rules. Setup needs an admin in Claude and one in the connected app. On some connectors, express admin setup takes one approval on the connected app's screen.

Earlier updates

Dec 1, 2026
Nov 30, 2026
All updates