Three new role-based Claude certifications

Three new role-based Claude certifications are now available to Claude Partner Network members, joining Claude Certified Architect: Foundations.

Share

Claude Partner Network members can now earn four role-based Claude certifications. Claude Certified Associate: Foundations, Claude Certified Developer: Foundations, and Claude Certified Architect: Professional join Claude Certified Architect: Foundations.

Exams are proctored and identity-verified, delivered through Pearson Professional Assessments, and people who pass get a digital badge, so a services firm can show that its practitioners can design and deliver Claude solutions for clients.

Certification preparation courses are available in the Anthropic Partner Academy. Firms can apply to the Claude Partner Network.

Earlier updates

Jul 23, 2026
Jul 22, 2026
Jul 21, 2026
Jul 16, 2026
Jul 14, 2026
All updates