DeprecatedDec 21, 2026

The experimental advisor in Claude Code turns off in January

Starting January 5, 2027, the experimental advisor feature turns off when you use Claude Code through Anthropic's own API and apps, and for now you can turn it back on with an environment variable.

Related links
Share

Starting January 5, 2027, the experimental advisor feature turns off in the Claude Code CLI, Claude Desktop, and VS Code when you use Claude Code through Anthropic's own API and apps, except Claude Enterprise in AWS Marketplace.

Models have become much more capable since we introduced the advisor, so most tasks no longer need a second model's input. If you still want a second opinion from a stronger model, you can ask Claude to use a subagent with that model.

For now, you can turn the advisor back on with an environment variable. When it's on, advisor calls count toward your plan's usage limits or are billed, depending on your plan and the advisor model.

Earlier updates

Dec 19, 2026

Also shipped this week: December 14–18

Developers can now use the keyboard to select text and open links in Claude Code's fullscreen mode and bring back older messages in VS Code, and admins can set up company sign-in for Claude Code through their LLM gateway.

Dec 18, 2026
All updates