BetaMay 11, 2026

Agent view is now available in Claude Code

Run several Claude Code sessions in parallel, send them to the background, and see which ones need you, from one screen in the Claude Code CLI.

Surface
CLI
Department
Engineering
Related links
Share
Claude Code agent view listing sessions that need input or are working, with a question open

Agent view is now available in the Claude Code CLI, making it easier to run multiple Claude Code sessions in parallel without losing track of them. It gives you one list of every session you have: running, waiting on you, or done.

Each row shows the session, its last response, and when you last touched it. Select a row to peek at the last turn and answer inline, or press Enter to attach.

Press the left arrow from any session or run claude agents in the CLI to open agent view. Send an existing session to the background with /bg, or start one in the background with claude --bg. Agent view is a research preview on Pro, Max, Team, Enterprise, and Claude API plans.

Earlier updates

May 11, 2026
May 7, 2026
May 6, 2026
May 5, 2026
May 4, 2026
Apr 30, 2026
All updates