BetaJun 18, 2026

Claude Code can turn its work into shareable artifacts

Capture a session as a live web page, like a PR walkthrough or a dashboard, that updates as the work moves on.

Feature
Artifacts
Department
Engineering
Account type
TeamEnterprise
Share
Claude Code terminal publishing a returns dashboard as an artifact with a claude.ai link

Claude Code can now capture its work as an artifact: a live, interactive web page built from your full session context. Think pull request walkthroughs, system explainers, dashboards, and release checklists that update as the session works.

Every artifact is private to its author by default. Admins manage access with an organization toggle and role-based scoping, set retention policies, and get visibility through the Compliance API.

Artifacts are in beta for Team and Enterprise organizations, from the Claude Code CLI and desktop app. The pages open in any browser.

Earlier updates

Jun 17, 2026
Jun 15, 2026
Jun 12, 2026
Jun 11, 2026
Jun 9, 2026
All updates