Auto mode is becoming the default mode in Claude Code

From August 14, new sessions on Pro, Max, and Team run in auto mode, and its classifier overhead is no longer charged.

Department
Engineering
Account type
IndividualTeam
Related links
Share
New Claude Code session launched with claude, its mode line already reading auto mode on

Starting August 14, new Claude Code sessions on Pro, Max, and Team plans run in auto mode. If you have pinned a default, nothing changes. If you chose a different default yourself, a one-time prompt may ask whether you'd like to switch.

The auto mode classifier uses a small number of extra tokens per tool call. As of August 7, we no longer charge Claude Code users on Pro, Max, and Team plans for that overhead.

Auto mode stays opt-in on Claude Enterprise, the Claude API, Claude Platform on AWS, Amazon Bedrock, Google Cloud, and Microsoft Foundry. Enterprise admins can make it the default through managed settings.

Earlier updates

Aug 7, 2026
Aug 6, 2026
Aug 5, 2026
Aug 3, 2026
Jul 28, 2026
All updates