Enterprise custom roles now cover cloud sessions and Remote Control

Owners can control access to Claude Code cloud sessions and Remote Control by role.

Department
IT and admins
Account type
Enterprise
Share
A custom role's Capabilities tab with Claude Code cloud sessions and remote control on

Claude Code cloud sessions and Remote Control are permissions in Enterprise custom roles, so you can now roll them out to the teams that are ready instead of the whole organization at once. Edit a custom role in your admin settings to set them.

Turning either on in admin settings asks for confirmation and lists the custom roles that have that permission, so you can see who gets access before it happens.

Earlier updates

Oct 23, 2026
Oct 22, 2026
Oct 21, 2026
All updates