Claude Code cloud sessions are now generally available

Claude Code cloud sessions, formerly Claude Code on the web, are now generally available after their research preview.

Surface
Web
Department
Engineering
Share

Claude Code cloud sessions are now out of research preview. Cloud sessions run on Anthropic-managed cloud infrastructure and keep working when your laptop is closed, so you can hand off a task and step away instead of keeping your own computer open until it finishes.

Cloud sessions are available on Pro, Max, and Team plans, and to Enterprise users with premium seats or Chat + Claude Code seats. Start one at claude.ai/code, from the Code tab in the Claude mobile app, from the desktop app, or with claude --cloud.

Existing Pro and Max subscribers get a one-time credit for cloud sessions, $100 on Pro and $250 on Max, separate from usage limits. Claim it at claude.ai/code/claim-credit or with /claim-credit in the CLI by October 7, 2026; credits expire November 4, 2026. Terms apply.

Earlier updates

Sep 23, 2026
Sep 22, 2026
Sep 18, 2026
Sep 17, 2026
All updates