BetaNov 12, 2026

Code Mode trims tool output in Claude Code

In Claude Code, Claude can now write JavaScript that calls your tools, including MCP tools, and reads back only what it needs, as an experimental opt-in.

Department
Engineering
Related links
Share

Claude Code now has Code Mode, an experimental opt-in in which Claude writes JavaScript that makes several tool calls in one step. Without Code Mode, Claude requests tool calls such as Bash, Read, or Edit directly and reads each result before deciding what to do next.

The code can call MCP tools, use one result in the next call, and return only the part Claude needs to read. Ask how many messages are in a Slack thread, and Claude gets back a number instead of the whole thread. You still see the tool calls, and Ctrl+O shows the code.

Code Mode is off by default and may change or be removed in any release. It works in interactive terminal sessions with a Claude subscription or Claude Console account, on Claude Opus 5.5, Claude Sonnet 5.5, Claude Haiku 5.5, or Claude Fable 5.2.

It isn't available through gateways, or for organizations that use the HIPAA configuration or zero data retention. To try it, set

CLAUDE_CODE_EXPERIMENTAL_CODE_MODE=1

and run claude on version 2.1.323 or later. The Code Mode docs list other requirements.

Update, December 10: Code Mode now also works through cloud providers such as Amazon Bedrock, Google Cloud's Agent Platform, and Microsoft Foundry, on version 2.1.331 or later. See the requirements for more details.

Earlier updates

Nov 10, 2026
All updates