Admins can block specific models in Claude Code

A new managed setting blocks specific models, even when your list of available models allows them.

Department
IT and admins
Account type
TeamEnterpriseAPI
Related links
Share
Claude Code managed-settings.json with deniedModels blocking claude-opus-5-5 highlighted

Admins can now block specific models in Claude Code with the deniedModels managed setting, even when availableModels allows them.

If your team approves each model before it's used, set availableModelsMatch to exact and an availableModels entry allows only the version it names, so new releases stay blocked until you list them.

Earlier updates

Sep 25, 2026
Sep 24, 2026
Sep 23, 2026
Sep 22, 2026
All updates