Claude Code can now keep working instead of stopping at a permission prompt

With one setting, a call that would wait for your approval is denied and the turn goes on, so unattended sessions stop less often.

Department
Engineering
Share

An unattended Claude Code session no longer has to stop and wait at a permission prompt. Set permissions.denyInsteadOfPrompting to true, and a tool call that would have waited for you is denied while the turn continues. Pair it with auto mode, and any call that would still need a prompt is denied.

It works in terminal sessions, -p runs, the VS Code extension, local desktop sessions, subagents, and agent teams, from Claude Code 2.1.319.

You set it in your user settings or an organization sets it in managed settings, and a repository can't set it for you. It also takes away Claude's question and plan tools, so leave it off when you want Claude to ask.

Earlier updates

Nov 6, 2026
Nov 5, 2026
Nov 4, 2026
All updates