Theme Claude Code on desktop

You can now theme Claude Code in the Claude desktop app with mods, setting the Code tab's colors and a backdrop behind your conversation.

Feature
Plugins
Surface
Desktop
Department
Engineering
Related links
Share

Mods could already change what Claude Code does, and now they can change how the Code tab looks too. You can set the Code tab's colors, pick light or dark mode, and put a backdrop behind the conversation, including an animated one.

To start, ask Claude in a local Code tab session to make a mod, like cream in light mode and dark brown in dark mode.

Theming is available now in the Code tab of the Claude desktop app, and changing colors needs Claude Code 2.1.324 or later.

Earlier updates

Nov 12, 2026
Nov 10, 2026
All updates