See your changes in a diff panel in Claude Code

In fullscreen mode, toggle /diff to open a panel beside the conversation that shows your uncommitted changes as Claude edits.

Surface
CLI
Department
Engineering
Related links
Share
Claude Code's /diff panel listing refunds.js with one added line, beside a /diff prompt card

In fullscreen mode, toggle /diff in Claude Code to open a panel beside the conversation that shows your uncommitted changes as Claude edits. You can review what Claude is doing while it does it and catch a wrong turn early, without switching windows or running git diff.

Earlier updates

Sep 3, 2026
Sep 2, 2026
Sep 1, 2026
All updates