BetaMay 28, 2026

Dynamic workflows let Claude Code run hundreds of subagents

Claude writes its own orchestration script, fans a big job out to parallel subagents, and checks the work first.

Department
Engineering
Related links
Share
Dynamic workflows let Claude Code run hundreds of subagents

Some jobs are too big for one agent in one pass: a bug hunt across a whole service, or a migration that touches hundreds of files. Claude Code can now write an orchestration script and run tens to hundreds of subagents in parallel in a single session, checking the results before anything reaches you.

Ask Claude to create a workflow, or turn on the ultracode setting. Dynamic workflows are available as a research preview on Max, Team, and Enterprise plans.

Earlier updates

May 28, 2026
May 27, 2026
May 21, 2026
May 19, 2026
May 13, 2026
May 12, 2026
All updates