Nov 10, 2026

Fast mode in Claude Code is now supported on Google Cloud

In the Global, US, and EU regions, falling back to standard speed if Google Cloud refuses it.

Feature
Fast mode
Department
Engineering
Account type
API
Share
Claude Code terminal on Fable 5.2 via Google Vertex AI shows /fast turning fast mode on

You can now use fast mode in Claude Code on Google Cloud with Claude Fable 5.2, in the Global, US, and EU regions. If Google Cloud refuses it, Claude Code falls back to standard speed. Update to Claude Code 2.1.322 or later to get it.

Earlier updates

Nov 10, 2026
Nov 9, 2026
Nov 6, 2026
All updates