Organizations can give every Claude Code user the same MCP servers

A new managed setting lets an organization provide HTTP or SSE MCP servers to every user.

Department
IT and admins
Account type
TeamEnterpriseAPI
Related links
Share

Organizations can now give every Claude Code user the same MCP servers from day one. The managedMcpServers managed setting provides HTTP or SSE servers using the same entry shape as .mcp.json. Entries that name a command to run are skipped.

allowedMcpServers governs only the servers users add themselves. To keep a managed server off, use deniedMcpServers.

Earlier updates

Sep 2, 2026
Sep 1, 2026
Aug 28, 2026
Aug 27, 2026
All updates