Admins can now cap the effort level in Claude Code

A new setting caps the effort level on every provider, including Amazon Bedrock, Google Cloud, and Microsoft Foundry.

Department
IT and admins
Account type
TeamEnterpriseAPI
Related links
Share

Admins can now keep spend predictable by capping the effort level in Claude Code. Set maxEffortLevel at the top level of your settings or per model under modelSettings, and it applies on every provider, including Amazon Bedrock, Google Cloud, and Microsoft Foundry. Users can still pick a lower level.

Earlier updates

Sep 8, 2026
Sep 4, 2026
Sep 3, 2026
Sep 2, 2026
All updates