BetaNov 6, 2026

Claude Code keeps working while an MCP server runs a long job

When a server runs a call as a task, it moves to the background right away and Claude gets the result when it finishes.

Feature
Plugins
Department
Engineering
Related links
Share
Claude Code terminal: Claude edits refunds.js while an MCP export task runs, then it completes

A long job on an MCP server, like a report export or a build, no longer holds up your session. When the server runs a tool call as a task, Claude Code moves it to the background right away, Claude keeps working, and the result comes back when the job ends.

See and stop tasks in /tasks. A task on a remote server keeps running after you exit, and resuming the same session picks it up again.

MCP tasks are in public beta in the Claude Code terminal, with a server that supports them and is connected on protocol revision 2026-07-28. VS Code and the desktop app don't have them yet. To make Claude wait instead, set CLAUDE_CODE_DISABLE_MCP_TASK_BACKGROUND.

Earlier updates

Nov 6, 2026
Nov 5, 2026
All updates