Organizations can curate Claude Code's model list and show contracted prices

A new setting curates the model list with an ordered, labeled set of models, including Amazon Bedrock and Google Cloud IDs.

Department
IT and admins
Account type
TeamEnterpriseAPI
Related links
Share
Claude Code managed settings code adding a labeled modelPicker list of Bedrock models

Organizations can now decide which models developers see under /model, and show the prices they pay for them. A modelPicker setting curates the list with an ordered, labeled set of models, including Amazon Bedrock and Google Cloud model IDs, added to or replacing the built-in lineup.

The modelPricing managed setting makes /cost, the status line, and telemetry use your contracted rates instead of list price.

If your organization doesn't allow API keys, developers can now sign in to Claude Code with their Console account by running /login, so no one has to create an API key first.

Earlier updates

Aug 25, 2026
Aug 24, 2026
Aug 21, 2026
Aug 20, 2026
Aug 19, 2026
All updates