A mod can now let read-only tool calls through and ask a person about the rest

A mod can now see when a tool reports its call as read-only, so a hook can let those calls through and ask about the rest.

Feature
Plugins
Department
Engineering
Related links
Share
Mod hook code: tool.check lets read-only GitHub calls through and asks a person about the rest

A mod's tool.check event now has e.isReadOnly, set when the tool reports the call as read-only, so a hook can now let those calls through and ask about the rest.

Its answer can also carry decider: "person": only the permission dialog or a host's callback can then approve the ask, and where nobody can be asked the call is refused with the mod's reason.

settings.read hooks now receive each settings layer and can rewrite the merged settings, so a managed mod can make an organization's setting a ceiling. And when a plugin that runs first skips one of your mod's hooks, the transcript says so, naming the event and the plugin.

Earlier updates

Oct 19, 2026
Oct 15, 2026
Oct 14, 2026
All updates