The Monitor tool is now supported on Amazon Bedrock, Google Cloud, and Microsoft Foundry

The tool that lets Claude watch logs and status as they change now works on all three clouds, and with telemetry off.

Department
Engineering
Account type
API
Related links
Share

The Monitor tool and plugin monitors now work on Amazon Bedrock, Google Cloud, and Microsoft Foundry, and when telemetry or nonessential traffic is disabled.

Monitor runs a command in the background and feeds each output line back to Claude, so it can wait on a build or a deploy and respond when something happens, instead of sleeping and checking back.

Long foreground sleeps are blocked in those setups too. You'll need Claude Code 2.1.310 or later.

Earlier updates

Oct 23, 2026
Oct 22, 2026
Oct 21, 2026
Oct 20, 2026
All updates