BetaSep 17, 2026

Claude Code's redesigned projects are now available in beta

Describe what needs to get done and Claude manages the work: it scopes, runs parallel threads, reviews, and assembles.

Feature
Projects
Department
Engineering
Account type
Individual
Share
Claude Code Projects beta: three threads working at once, beside the Code sidebar, Projects selected

In a Claude Code project, you describe what needs to get done and Claude manages the work: it scopes the request, runs parallel threads that open pull requests and run your tests, reviews what comes back, and assembles the result.

You can steer from your phone, and the work keeps going after you step away. Every thread adds to and draws from a shared project memory.

Available in beta for select Pro and Max Claude Code users, with more joining over the following week. The new version of projects is rolling out in stages, starting with Claude Code, and chat, Cowork, Team, and Enterprise follow.

Existing projects on Pro and Max stay as they are for now and will be upgraded later, and there's a waitlist for earlier access.

Earlier updates

Sep 17, 2026
Sep 16, 2026
Sep 15, 2026
Sep 14, 2026
All updates