Claude Code now reads AGENTS.md when a project has no CLAUDE.md

In a project with no CLAUDE.md, Claude Code now reads AGENTS.md instead, so projects that already keep their instructions there work as they are.

Department
Engineering
Related links
Share
Claude Code terminal showing no CLAUDE.md found; AGENTS.md loaded, then a normal turn

In a project with no CLAUDE.md, Claude Code now reads AGENTS.md instead. If your team keeps one instructions file for several coding tools, you don't need a second copy, and there's nothing to set up when someone opens the project for the first time.

You can change it under Project instructions in /config.

Requires Claude Code 2.1.277 or later, or 2.1.281 or later in some setups, such as on Amazon Bedrock or with telemetry off.

Earlier updates

Sep 18, 2026
Sep 17, 2026
Sep 16, 2026
All updates