Chromium can now run inside Claude Code's sandbox on Linux

A new setting lets sandboxed commands on Linux create user namespaces, which Chromium needs.

Surface
CLI
Department
Engineering
Related links
Share
Claude Code settings.json with sandbox.allowNestedUserNamespaces set to true

Sandboxed commands on Linux can now create user namespaces when you set sandbox.allowNestedUserNamespaces to true. Tools like Chromium need them to run, so developers who test in a browser can keep the sandbox on.

There's a real tradeoff: code from a sandboxed command can end up running outside the sandbox, so don't rely on any of the sandbox's restrictions while it's on. Turn it on only where you need it.

Earlier updates

Oct 20, 2026
Oct 19, 2026
Oct 15, 2026
All updates