Screen reader mode for Claude Code

Opt in to plain-text rendering built for screen reader users, with a flag, an environment variable, or a setting.

Surface
CLI
Department
Engineering
Related links
Share
Claude Code terminal in screen reader mode: plain labeled lines, set on with an env variable

If you use a screen reader, Claude Code has an opt-in mode that renders the interface as plain text, so you can now follow what Claude is doing without a terminal layout in the way.

Turn it on with claude --ax-screen-reader, by setting CLAUDE_AX_SCREEN_READER=1, or by adding "axScreenReader": true to your settings.

Earlier updates

Jul 14, 2026
Jul 10, 2026
Jul 9, 2026
Jul 8, 2026
Jul 7, 2026
All updates