BetaAug 6, 2026

Run Claude Code sessions on your own compute

Self-hosted environments, in public beta, run sessions inside your network instead of on our infrastructure.

Account type
TeamEnterprise
Share
Admin sidebar with Cloud environments selected, and a Healthy self-hosted environment list

You can now run Claude Code sessions on infrastructure you own with self-hosted environments. To set them up, open Manage self-hosted environments in admin settings.

You still start them from the web, mobile, desktop, or a routine. The difference is where they run: inside your network, close to your internal services, your toolchains, and your security controls.

For most enterprises we still recommend the hosted offering, which leaves you nothing to run or maintain. Self-hosting is for teams whose network, tooling, or compliance requirements call for it, and it needs a team to own setup and upkeep.

Self-hosted environments are in public beta on Team and Enterprise plans. They are off by default and not currently available to organizations using zero data retention.

Earlier updates

Aug 5, 2026
Aug 3, 2026
Jul 28, 2026
Jul 24, 2026
All updates