Claude Code settings by group

Enterprise Owners can now give each group of members its own Claude Code settings instead of one configuration for everyone.

Department
IT and admins
Account type
Enterprise
Share

Owners on Enterprise plans can now give each group its own Claude Code server-managed settings, instead of one organization-wide configuration. Groups come from your identity provider through SCIM, or you create them in the admin console.

Group-based Claude Code settings are generally available, except for organizations with HIPAA enabled. A group's model limits apply only in local sessions.

You rank the groups. Each member gets the whole configuration of their highest-ranked group, and configurations don't merge. Members in no group get the Everyone else configuration if you set one, and no server-managed settings if you don't.

Nothing changes until an Owner or Primary Owner switches to group-based configurations, and they can switch back. Before you switch, the Check effective settings tool shows what a member would receive. Start in Claude Code managed settings, and read how group settings work.

Earlier updates

Nov 10, 2026
Nov 9, 2026
All updates