
/skill-doctor now lists which loaded skills go unused in Claude Code and what each one costs in context. Every skill that loads takes up room in the conversation, so this shows you which to remove, instead of leaving you to guess.
The /skill-doctor command lists which loaded skills go unused and what each one costs in context, so you can prune the ones you don't need.

/skill-doctor now lists which loaded skills go unused in Claude Code and what each one costs in context. Every skill that loads takes up room in the conversation, so this shows you which to remove, instead of leaving you to guess.
In fullscreen mode, toggle /diff to open a panel beside the conversation that shows your uncommitted changes as Claude edits.

Describe agents, environments, skills, memory stores, and deployments in files, run ant apply, and approve the plan.
In beta on Pro and Max plans, Claude can now use apps on your Mac in the background in Claude Cowork and Claude Code.
On Team and Enterprise plans, you can now share a plugin with specific colleagues the way you share skills, or with groups on Enterprise plans once an admin allows it.
A new managed setting lets an organization provide HTTP or SSE MCP servers to every user.
A blueprint for two kinds of agent: a shopping agent that acts for the customer and a merchant agent that acts for the store.

Eligible enterprises can now request access to Enterprise Frontier Safeguards, which starts rolling out later this fall and will store data in cloud infrastructure they control.
Three betas for long conversations: per-message effort, turn-scoped system messages, and progress notes from thinking.