Claude Code's native downloads are smaller, and it uses less memory

The native binary is now zstd compressed, so native install and auto-update downloads drop from about 340 MB to about 75 MB on Linux x64.

Surface
CLI
Department
Engineering
Related links
Share

Claude Code's native install and auto-update downloads drop from about 340 MB to about 75 MB on Linux x64, because the native binary is zstd compressed. Code loads on demand instead of the whole bundle staying in memory, which saves roughly 40 to 70 MB per session.

Startup is faster too: sandbox and MCP setup no longer hold up the first frame.

Earlier updates

Aug 25, 2026
Aug 24, 2026
Aug 21, 2026
Aug 20, 2026
Aug 19, 2026
All updates