Forked subagents in Claude Code now start out knowing your conversation

A forked subagent inherits the full conversation and prompt cache, so it starts with everything you already covered.

Department
Engineering
Related links
Share
Claude Code terminal calling a fork subagent, with the Agent tool input in its own card

A subagent in Claude Code can now start out knowing what you've already discussed. Forking is on by default: a subagent started with subagent_type: "fork" inherits the full conversation and its prompt cache, instead of starting from a blank context.

In interactive sessions, agent spawns that aren't teammates also run in the background by default, so you can keep working while they go.

Earlier updates

Aug 12, 2026
Aug 11, 2026
Aug 10, 2026
Aug 7, 2026
Aug 6, 2026
Aug 5, 2026
All updates