Your claude.ai skills and plugins come with you to Claude Code

Skills and plugins you've enabled on your claude.ai account now sync to Claude Code sessions in the terminal that are signed in with the same account.

Feature
Plugins
Surface
CLI
Department
Engineering
Related links
Share
Claude Code's Skills list with five skills, each labeled claude.ai sync

Skills and plugins you've enabled on your claude.ai account now sync to Claude Code sessions in the terminal that are signed in with the same account, so you don't have to install them twice or keep two copies in step.

If Claude edits a synced skill in the terminal, Claude Code tells you the change isn't saved to your account and how to save it. To opt out, set syncClaudeAiSkills or syncClaudeAiPlugins to false.

Earlier updates

Sep 17, 2026
Sep 16, 2026
Sep 15, 2026
All updates