Type ultrathink to run one turn at xhigh effort

In the terminal, ultrathink can raise that turn to xhigh effort on supported models without changing your session's setting.

Surface
CLI
Department
Engineering
Related links
Share
Claude Code terminal: rainbow ultrathink in the prompt, spinner says thinking with xhigh effort

Typed in the terminal, ultrathink can now raise that turn to xhigh effort on Claude Opus 5.5, Claude Sonnet 5.5, Claude Haiku 5.5, and Claude Fable 5.1 through the Claude API, without changing your session's effort setting.

Type it while Claude is working and it raises the rest of that turn. It requires Claude Code 2.1.311 or later.

The word shows in rainbow colors only where it can raise effort, so not when it's quoted, part of a file path, or held back by a lower effort limit. On a provider where it can't, such as Amazon Bedrock, set the effort level instead.

Earlier updates

Oct 26, 2026
Oct 23, 2026
Oct 22, 2026
Oct 21, 2026
All updates