Claude is now available on Apple Watch

Talk with Claude from your wrist. Claude for Apple Watch is available on all plans.

Product
Claude
Feature
Voice
Surface
Mobile
Related links
Share
Claude's Apple Watch screen thinking, with mic and cancel buttons, on a sage green background

You can now talk with Claude from your wrist. Start a new voice conversation or approve actions, like asking what to make for dinner while you walk.

Claude for Apple Watch is available on Free, Pro, Max, Ultra, Team, and Enterprise plans. On Enterprise, it's off by default at launch, and an owner can turn it on. It isn't available to some organizations, including those that have enabled HIPAA. To start, update Claude on your iPhone, then open Claude on your watch with your iPhone nearby. If Claude doesn't appear on your watch, install it from the Watch app on your iPhone.

Earlier updates

Dec 1, 2026
Nov 30, 2026
All updates