BetaOct 8, 2026

Claude Dashboards and Claude Motion are now available in beta

Ask Claude for a dashboard that stays current with your data, or an animated explainer built as code you can edit.

Feature
Artifacts
Share
A Store returns dashboard marked Updated now, with a bar chart of returns by store

Claude Dashboards and Claude Motion are now available in beta:

  • Claude Dashboards connects to a data platform such as Amazon Redshift, BigQuery, ClickHouse, Databricks, or Snowflake, and works with your other connectors, such as Salesforce. Ask a question in plain language, and Claude builds the dashboard and keeps it current as the data changes. Each chart shows the query behind it. It is in beta on paid plans.
  • Claude Motion animates your text, charts, shapes, and images by writing code, not by calling a video generation model. Because it is code, any word, number, or timing stays editable. It is in beta on Team and Enterprise plans.

On Enterprise, both are off by default. Admins turn them on in Organization settings > Artifacts.

Earlier updates

Oct 8, 2026
Oct 7, 2026
Oct 6, 2026
All updates