Claude Data certified queries and live sharing now generally available

Certified queries and live sharing in Claude Data are now out of beta.

Product
Claude
Feature
Artifacts
Department
Data science
Account type
TeamEnterprise
Share

Certified queries and live sharing in Claude Data are now generally available. Your data team can certify the official queries it has approved, so new dashboards can reuse them, and any chart built on a certified query carries a badge.

On Team plans, certified queries and live sharing are both on by default. For most Enterprise organizations, certified queries turn on by default on January 6, 2027. Live sharing stays off by default on Enterprise plans. Organizations that turned live sharing on during the beta keep it on.

With live sharing, people in your organization who open a dashboard you've shared see results from your connections, even if they don't have access to the data source behind it. Live sharing covers just the queries the dashboard needs.

Certified queries and live sharing are available in Claude Data on Team and Enterprise plans, on web, desktop, and mobile, and need a data connector, such as a warehouse or CRM.

Admins can turn Claude Data on or off at any time in Organization settings > Artifacts, and can turn live sharing on or off separately in the same place.

Earlier updates

Dec 17, 2026

Dictate with quick write

Quick write, now rolling out in beta, lets you dictate with Claude in other apps on macOS, Windows, and Linux (X11), and what you say is typed where your cursor is.

A dictation bar listening below an email draft, with typed words ending at a blue text cursor
Dec 16, 2026
All updates