Claude Dashboards is now generally available as Claude Data

It adds data stories, certified queries, live sharing, design systems, caching, and tracked changes. Certified queries and live sharing are in beta.

Product
Claude
Feature
Artifacts
Department
Data science
Share
The shared Pie pre-orders dashboard with stat cards and a flavor chart

Claude Dashboards is now generally available, and it's called Claude Data because it covers more than dashboards. Claude can help you draft data stories or narrated videos from your metrics, for you to review before you share them.

Dashboards can follow your design system and load faster with caching, and you can set a refresh cadence for each one. Tracked changes show who edited what, so you can go back to an earlier version.

Certified queries and live sharing are in beta. Your data team can certify the queries everyone should use, and charts built on them carry a certified badge. With live sharing, colleagues see up-to-date numbers when they open a shared dashboard, even without access to the connectors behind it. They see the results of the queries you've approved, and can't run others with your access.

Claude Data is on all paid plans, on web, desktop, and mobile, and needs a data connector, such as a warehouse or CRM. It's on by default on Team plans and turns on by default on Enterprise plans on November 20. Admins can change that at any time in Organization settings > Artifacts.

Earlier updates

Nov 10, 2026
Nov 9, 2026
Nov 6, 2026
Nov 5, 2026
All updates