Dec 14, 2026

Claude Design is now built into Claude

You can now go from an idea to a design in the same Claude conversation, so we closed the separate site at claude.ai/design on December 14, 2026.

Product
Claude
Share

Claude Design now works inside Claude, so you can start a design in any chat, in Claude Code, or from the Artifacts page, and new designs open on a full canvas.

Claude Design is available on Free, Pro, Max, Ultra, Team, and Enterprise plans.

Since designing no longer needs a separate site, we closed claude.ai/design on December 14, 2026, and going there now opens Claude.

If you still have projects from that site, the Help Center covers how to move or download them before they're deleted. Chats and comments from claude.ai/design don't move over and can no longer be read.

Earlier updates

Dec 14, 2026
Dec 13, 2026
Dec 12, 2026
Dec 11, 2026
All updates