BetaJun 17, 2026

Claude Design now follows your design system

Claude Design keeps to your components across projects, edits on the canvas, and hands off to Claude Code.

Feature
Design
Department
Design
Share
Claude Design now sticks to your design system

Claude Design now keeps to your design system across projects, lets you edit directly on the canvas, and connects to more of the tools you use. It also has a new home in the sidebar of the Claude desktop app.

Moving between design and code is easier too. Use /design-sync to pull in your design system, hand a finished design to Claude Code, or start from a Claude Code session with /design. Larger teams also get a new admin role, which can approve a single standard system and lock down edits.

Claude Design now shares usage limits with the rest of your work in Claude. It is in beta on paid plans: on by default on Pro, Max, Ultra, and Team, and off by default on Enterprise until an admin turns it on.

Earlier updates

Jun 15, 2026
Jun 12, 2026
Jun 11, 2026
Jun 9, 2026
All updates