Dec 1, 2026

Claude Design has moved into Claude

Claude Design now lives in Claude. The standalone site at claude.ai/design will close on December 14, so move or download your projects before then.

Product
Claude
Related links
Share

Claude Design now lives inside Claude as an artifact type on every plan. The standalone site at claude.ai/design closes on December 14, 2026.

To keep a project, its owner chooses Move to Claude in that project or downloads it as a ZIP with the project's files. Chats and comments aren't included either way. A move can't be undone, and the original becomes read-only. Move to Claude is rolling out to paid plans in stages. Design systems that have already moved become read-only on the standalone site once Move to Claude reaches your organization.

Organizations with the HIPAA-ready configuration can move projects once an Owner turns on Artifacts and Design, and those with zero data retention (ZDR) for Claude Code can once an Owner turns on artifacts. Moved projects and design systems aren't covered under your business associate agreement (BAA), so keep protected health information (PHI) out of them, and ZDR doesn't cover artifacts.

To keep anything that can't be moved, its owner downloads it as a ZIP before December 14.

Earlier updates

Dec 1, 2026
Nov 30, 2026
Nov 24, 2026
All updates