BetaJun 30, 2026

Claude Desktop is now available on Linux

Claude Desktop is now in beta on Ubuntu and Debian, with chat, Claude Cowork, and Claude Code in one app.

Surface
Desktop
Related links
Share

Claude Desktop now runs on Linux in beta, so you can work with Claude in its own app instead of a browser tab or the terminal. Chat, Claude Cowork, and Claude Code work as they do on macOS and Windows, apart from Computer Use and dictation.

Chat, Claude Cowork, and Claude Code are available on all paid plans. The app runs on Ubuntu and Debian, on x64 and arm64.

To start, add Anthropic's apt repository and run

sudo apt install claude-desktop

After that, updates come with your regular system package updates.

Earlier updates

Jun 30, 2026
Jun 29, 2026
Jun 26, 2026
Jun 25, 2026
Jun 23, 2026
Jun 22, 2026
All updates