BetaJun 22, 2026

The full Claude Desktop app is now available on AWS, Google Cloud, and Microsoft Foundry

Organizations on AWS, Google Cloud, and Microsoft Foundry now get chat, Cowork, and Claude Code in one desktop app.

Surface
Desktop
Department
IT and admins
Account type
API
Related links
Share

If your organization uses Claude Desktop through AWS, Google Cloud, or Microsoft Foundry, you now get chat as well as Claude Cowork and Claude Code, all in one app, in beta. Each surface has its own policy key, so you decide who gets what.

Inference goes through the cloud provider you configure, and conversation history is stored locally. IT teams can roll the app out with per-user SSO, MDM policy templates, and an offline installer, and a Microsoft 365 connector can run entirely on the device.

Earlier updates

Jun 18, 2026
Jun 17, 2026
Jun 15, 2026
Jun 12, 2026
All updates