Submit plugins to the Claude directory with a new submission portal

Developers on paid Claude plans can now submit plugins to the Claude directory through a new submission portal.

Feature
Plugins
Department
Engineering
Share
Plugin submission form steps behind a submitted plugin's In review status page

Developers on paid Claude plans can now submit plugins to the Claude directory through a new submission portal. You can point it at a remote MCP server, or submit a GitHub repo that bundles MCP servers and skills.

Each submission is validated and safety-scanned as soon as you send it. The portal shows review status and recommended changes, and once a plugin is approved, you decide when to publish it.

Once a plugin is live, usage analytics show installs by product surface and version, how often the listing is viewed, and which searches lead to it.

Claude supports MCP 2.0, with the MCP Apps and Enterprise Managed Auth extensions.

Earlier updates

Sep 24, 2026
Sep 23, 2026
Sep 22, 2026
Sep 18, 2026
All updates