Dec 14, 2026

Claude Docs links can now open without an account

Most new Claude Docs you share by link can now open for people who don't have a Claude account.

Product
Claude
Feature
Artifacts
Related links
Share
Diagram of a Claude Docs page, shared with anyone with the link, viewable with no Claude account

Most new Claude Docs you share with Anyone with the link now open for people without a Claude account, so someone outside your organization can read your doc without creating an account first.

To share one, open the doc, click Share, and choose Anyone with the link. People who open a doc from the link can only view it.

Sharing with Anyone with the link is available on Free, Pro, Max, and Ultra plans, and on eligible Team and Enterprise plans. On Team and Enterprise plans, organization Owners decide whether people can share with Anyone with the link, using External sharing in Organization settings > Artifacts.

Earlier updates

Dec 13, 2026
Dec 12, 2026
Dec 11, 2026
Dec 10, 2026
All updates