Dec 10, 2026

Claude Duet is out of research preview

Claude Duet, our proactive agent that checks connected tools like your email and calendar and picks up tasks without waiting to be asked, is out of research preview. Available on Pro, Max, Ultra, and Team plans.

Account type
IndividualTeam
Share
Phone with the Claude Duet app open on a morning brief: interview scheduling and a permit awaiting OK, on lavender

Claude Duet is out of research preview, with no waitlist. It's available on iOS, Android, Mac, and the web to all Pro, Max, Ultra, and Team subscribers, except in the EEA, the UK, and Switzerland, where we are working to add support. On Team plans, it turns on December 17, 2026, and owners can turn it on sooner or keep it off.

What we learned shaped the version of Claude Duet rolling out today in four ways: it finishes more of the work, interrupts you less often, integrates more deeply with other Claude products, and shows you more of what it's doing.

It’s built to check with you before taking important actions, like sending an email or making a purchase, but it won’t always ask first, for example when it runs a task you’ve scheduled.

Earlier updates

Dec 10, 2026
Dec 9, 2026
All updates