BetaOct 21, 2026

Claude Duet can now pay with Link

Claude Duet can pay for purchases you approve with Link, Stripe's digital wallet, which you connect to get started.

Feature
Plugins
Share

Claude Duet can now pay with Link, Stripe's digital wallet, for purchases you approve. To start, select the Plugins icon in Claude Duet, then Payments, then Link.

Link in Claude Duet is available on Pro, Max, and Ultra plans in the US, with a US payment method.

Ask Claude Duet for something, like ink for the office printer, and it finds the item and asks you to approve the purchase. Once you approve the amount in the Link mobile app or at app.link.com, Claude Duet pays with a one-time card limited to that amount.

Claude Duet doesn't have access to your full card or bank account numbers.

Earlier updates

Oct 20, 2026
Oct 19, 2026
Oct 15, 2026
All updates