BetaOct 21, 2026

Claude Duet is now available as a research preview

Claude Duet is a new app with Claude as a proactive agent. Access is by waitlist, starting with US Pro, Max, and Ultra subscribers.

Account type
Individual
Share
Claude Duet opens as a research preview

Claude Duet, a new app in which Claude acts as a proactive agent, is now available as a research preview for Pro, Max, and Ultra plans.

Claude brings you what needs your attention, does the tasks you hand it, keeps going after you step away, and can take action in the apps you've connected.

Claude Duet carries over your memory, skills, and connected apps from your Claude account, and has a virtual machine with its own browser, so your laptop or phone doesn't have to be on.

You can use it on claude.ai or as a standalone app on iOS and Android. During the research preview, it's included in those plans and shares their usage limits. Access is by waitlist, starting in the US.

Earlier updates

Oct 21, 2026
Oct 20, 2026
Oct 19, 2026
All updates