Claude Fable 5.1 and Claude Mythos 5.1

Claude Fable 5.1 succeeds Claude Fable 5 for long-running agentic coding, knowledge work, and research.

Related links
Share
Claude model menu open under the message box with Fable 5.1 checked

Claude Fable 5.1 succeeds Claude Fable 5 for long-running agentic coding, knowledge work, and research. Claude Mythos 5.1 ships alongside it for Project Glasswing participants.

Both models have a 1M token context window by default, 128K max output tokens, and always-on adaptive thinking, at $10 / $50 per million tokens, the same as Fable 5. Cache reads drop to $0.25 per million tokens. Fable 5.1 is on the Claude API, Amazon Bedrock, Google Cloud, and Microsoft Foundry.

  • tool_choice types any and tool return a 400 on these models; use strict tool use or structured outputs instead
  • Thinking blocks can be sent back only to the model that produced them or a newer one

Earlier updates

Aug 28, 2026
Aug 27, 2026
Aug 26, 2026
All updates