Claude Fable 5.2 and Claude Mythos 5.2

For your hardest, longest-running technical work, up to 30% faster than Claude Fable 5.1 and 20% cheaper. Claude Mythos 5.2 is for cyber and life sciences organizations in our verification programs.

Share
Messages API call in Python with the model set to claude-fable-5-2, highlighted

Claude Fable 5.2 takes on the most ambitious, open-ended technical work, like a software migration that runs for hours. It generates output up to 30% faster than Fable 5.1 and costs less: $8 and $40 per million input and output tokens, against $10 and $50.

For most coding and knowledge work, start with Claude Opus 5.5 and move up when the task outgrows it.

Pick it in the model selector, run /model fable in Claude Code 2.1.321 or later, or call claude-fable-5-2. It has a 1M token context window and 128K max output tokens, on the Claude API, Claude Platform on AWS, Amazon Bedrock, Google Cloud, and Microsoft Foundry.

Claude Mythos 5.2 is the same model for organizations in the Cyber and Life Sciences Verification Programs, and Claude Security now scans with it.

  • To use computer use with Fable 5.2, switch to the computer_toolset_20260801 toolset. Amazon Bedrock doesn't need it.
  • If you use the advisor tool with Fable 5.2, the advisor has to be Fable 5.2 or Claude Mythos 5.2.

Earlier updates

Nov 6, 2026
Nov 5, 2026
All updates