Claude Fable 5 and Claude Mythos 5

Claude Fable 5 is our most capable model open to all customers. Claude Mythos 5 goes to Project Glasswing participants.

Share
Code card of a Python Messages API call with the claude-fable-5 model line highlighted

Claude Fable 5 (claude-fable-5) is a Mythos-class model that we've made safe for general use, and the most capable model we have opened to all customers.

Claude Mythos 5 (claude-mythos-5) is the same underlying model with safeguards lifted in specific areas, for Project Glasswing participants. Both cost $10 per million input tokens and $50 per million output tokens.

Both have a 1M token context window with adaptive thinking always on, and Fable 5 runs safety classifiers.

Fable 5 is fully available on the Claude API and consumption-based Enterprise plans. Subscription plans get it in stages, and the announcement has the schedule.

Earlier updates

Jun 9, 2026
Jun 8, 2026
Jun 2, 2026
Jun 1, 2026
May 29, 2026
May 28, 2026
All updates