Dec 18, 2026

Have Claude find verification codes on Team plans

On Team plans, Claude can now find a two-step verification code during a browser task and fill it once you give your OK.

Product
Claude
Account type
IndividualTeam
Related links
Share
Verification code card showing a found code, with Dismiss, Type it instead and Fill in buttons

When a site asks for a two-step verification code partway through a task in the built-in browser in Claude Cowork, Claude in Chrome, or the cloud browser, you can now have Claude find the code in a connected app, like your email, and fill it with your OK. Claude can see the codes it finds, so you can type one yourself instead whenever you'd rather.

Having Claude find codes is now generally available on Team plans, and it's already available on Pro, Max, and Ultra plans. It's on by default, and admins can turn it off in Organization settings. On Enterprise plans, it will turn on by default on January 19, 2027. Team and Enterprise plans don't include the cloud browser.

Earlier updates

Dec 18, 2026
Dec 17, 2026

Dictate with quick write

Quick write, now rolling out in beta, lets you dictate with Claude in other apps on macOS, Windows, and Linux (X11), and what you say is typed where your cursor is.

A dictation bar listening below an email draft, with typed words ending at a blue text cursor
All updates