Claude for Excel, PowerPoint, and Word are now generally available

The three add-ins leave beta, Claude for Outlook enters public beta, and one conversation carries across all four.

Product
Claude
Related links
Share

Claude for Excel, PowerPoint, and Word are now generally available, and Claude for Outlook is in public beta. All four are open to Mac and Windows users on any paid plan.

Claude keeps the context of your conversation as you move between apps. You can triage an email in Outlook, draft the memo in Word, build the analysis in Excel, and turn it into a deck in PowerPoint without explaining the work again.

Admins deploy the add-ins from Microsoft AppSource through the Microsoft admin center. On Enterprise, you can stream prompts, tool calls, and document references to your own OpenTelemetry collector.

Earlier updates

May 6, 2026
May 5, 2026
May 4, 2026
Apr 30, 2026
Apr 28, 2026
Apr 23, 2026
All updates