Claude for Financial Advisors is now available

A plugin that bundles advisor skills with new connectors to portfolio platforms, CRMs, and planning tools.

Product
Claude
Feature
Plugins
Department
Finance
Share
Claude for Financial Advisors plugin page listing Wealthbox, Addepar and BlackRock connectors

Claude for Financial Advisors is now available. The plugin bundles advisor skills with new connectors to portfolio platforms, CRMs, and planning tools, including BlackRock, Addepar, Envestnet, iCapital, Orion, Wealthbox, Wealth.com, and Zocks.

The skills cover meeting prep, portfolio rebalance reviews, estate and tax briefs, post-meeting follow-up, and compliance review.

Claude prepares briefs and drafts and stages actions like CRM updates for the advisor to approve. Find the plugin in Cowork's plugin browser. We recommend Enterprise plans for registered investment advisers, for the audit logs that support recordkeeping.

Earlier updates

Sep 11, 2026
Sep 10, 2026
Sep 9, 2026
Sep 8, 2026
Sep 4, 2026
Sep 3, 2026
All updates