BetaOct 6, 2026

Claude now works inside Google Docs, Sheets, and Slides

The Claude for Google Workspace add-on is now in public beta on paid plans, with connectors to edit files from Claude.

Product
Claude
Feature
Plugins
Related links
Share
Claude side panels in browser windows open to Google Docs, Sheets, and Slides

Claude for Google Workspace is now in public beta on all paid plans. The add-on opens Claude in a sidebar next to your doc, sheet, or deck.

Claude can read the open file, see what you have selected, and make changes directly in it. In the default Ask before edits mode, each change appears as an approval card and Claude waits for your approval.

New Google Docs, Sheets, and Slides connectors, also in beta, work the other way around: start in Claude, and it creates and edits your Google files from the chat.

Admins can deploy the add-on to their domain or to selected groups from the Google Admin console. On Team and Enterprise plans, an Owner has to enable the connectors first. On Enterprise, the Compliance API, customer-managed encryption keys, and OpenTelemetry audit export apply to the add-on too.

Earlier updates

Oct 5, 2026
Oct 2, 2026
Oct 1, 2026
Sep 30, 2026
Sep 29, 2026
Sep 28, 2026
All updates