BetaJul 7, 2026

Claude Code and Cowork are now available in Claude for Government

Both are now in public beta in Claude for Government Desktop, delivered through a FedRAMP High authorized environment.

Surface
Desktop
Share

Public sector teams can now use Claude Code and Claude Cowork in Claude for Government Desktop, in public beta.

It's built on the same application our commercial customers use and delivered through a FedRAMP High authorized environment, so a team can modernize the software behind a public service or work directly with files on the desktop.

Administrators can set defaults, allocate and control spending across departments, and track usage per user and per model. Security teams get tamper-evident audit logs and documentation to support the agency's ATO process.

Earlier updates

Jul 7, 2026
Jul 2, 2026
Jul 1, 2026
Jun 30, 2026
Jun 29, 2026
All updates