Oct 5, 2026

Claude for Intune is now available

Organizations that manage iPhones and iPads with Microsoft Intune can now give employees a managed Claude app on both company and personal devices.

Product
Claude
Surface
Mobile
Department
IT and admins
Account type
Enterprise
Related links
Share

Claude for Intune is now available as a separate Claude app for iPhone and iPad. Your IT team can protect it with Microsoft Entra Conditional Access and Intune app-protection policies, whether the device belongs to your company or to an employee.

To get started, ask your account team or Claude support to enable Microsoft sign-in for your email domains. After your IT team finishes setup, employees download the app, listed as "Claude Intune," from the App Store or your Company Portal, then sign in with Microsoft and your company's SSO.

Claude for Intune is available on Enterprise plans with SSO set up for Claude.

Earlier updates

Oct 5, 2026
Oct 2, 2026
Oct 1, 2026
Sep 30, 2026
Sep 29, 2026
Sep 28, 2026
Sep 25, 2026
All updates