
A refreshed look for Claude's mobile apps is rolling out gradually, starting with Claude for iOS. Your chats, projects, and plan stay the same.
The new look needs iOS 26 or later and an up-to-date app. There's nothing to turn on.
A refreshed look is rolling out gradually to Claude for iOS, on iOS 26 or later.

A refreshed look for Claude's mobile apps is rolling out gradually, starting with Claude for iOS. Your chats, projects, and plan stay the same.
The new look needs iOS 26 or later and an up-to-date app. There's nothing to turn on.
The Claude Enterprise Analytics API now counts a chat in Chat and Cowork unified as a session on each UTC day that Claude successfully runs a Bash command or creates or edits a file in that chat, and the change is rolling out gradually.
Admins who manage Claude Desktop from the Enterprise Admin Console can now manage Claude Code and Claude for Excel, PowerPoint, Word, and Outlook there, in beta.
The Cyber Verification Program (CVP) is accepting constrained product applications for Defense Access. Data retention is required.
Computer use is rolling out gradually in beta to Team and Enterprise plans, and it stays off until an Owner or Primary Owner turns it on for the organization.
You can now ask Claude Code for a chart and see charts under metrics results from MCP servers, through easel, a new built-in mod.

One Plugins page now replaces the separate Skills, Connectors, and Plugins tabs on Free, Pro, Max, and Ultra plans.
Organizations that run Claude Desktop version 4.16336.0 or later through a third-party provider can now ask Claude for a design or slide deck and edit it, in beta.
In a public beta rolling out on Enterprise plans, your organization can now pick Microsoft Purview sensitivity labels, and Claude won't read the content of Microsoft 365 files and email that carry them, on a best-effort basis.