Claude for Manufacturing is now available

Claude for Manufacturing is a plugin with 17 skills and four connectors that drafts quotes, quality reports, and supplier requests from the systems you already run.

Product
Claude
Feature
Plugins
Department
Operations
Account type
TeamEnterprise
Share
Claude for Manufacturing selected in the plugin list, beside a plant quality report

You can now install Claude for Manufacturing on Team and Enterprise plans. For example, an estimator can have Claude read a customer's request, compare costs on similar jobs, and draft the quote.

The connectors are Autodesk Fusion, Infor, Microsoft 365, and Oracle NetSuite. For systems with no connector, save regular exports to Microsoft 365, and Claude works from the files. The skills are built to end with a person's review before work reaches a customer or supplier.

To start, install the Claude for Manufacturing plugin and tell Claude, “Set us up.”

Earlier updates

Nov 12, 2026
Nov 10, 2026
All updates