Claude for Outlook is now generally available

Claude for Outlook, the Claude add-in for your Outlook inbox and calendar, is now out of public beta and available on all paid plans.

Product
Claude
Related links
Share
Claude pane in Outlook beside an email, with a reply it drafted waiting unsent in the compose box

Claude for Outlook is now generally available on all paid plans, which makes all four Claude add-ins for Microsoft 365 generally available. In Outlook, Claude can triage unread mail, summarize long threads, and draft replies, in your voice if you let Claude learn it. Drafts stay unsent in the compose pane.

The add-in works in Outlook on the web, in new and classic Outlook on Windows, and in Outlook on Mac. Outlook on Windows and Outlook on Mac need a Microsoft 365 subscription. On every client, your mailbox must be on Exchange Online.

If you already use the add-in, you don't need to do anything. Installs, permissions, and Microsoft admin consent work as they did in beta. To start, install it from the Microsoft Marketplace.

Earlier updates

Nov 17, 2026
Nov 16, 2026
Nov 13, 2026
Nov 12, 2026
All updates