Claude for PowerPoint now builds slides in parallel

Claude for PowerPoint now builds several slides at once, so you can get a full deck back sooner.

Product
Claude
Share

Claude for PowerPoint now builds several slides at once, for faster decks.

Claude also follows the look and conventions of the deck or template you add to, starts from your templates, and picks a chart that fits your data.

Claude for PowerPoint is generally available on Pro, Max, Team, and Enterprise plans, on the web, Windows, and Mac in supported versions of PowerPoint. It uses your existing Claude account and its usage limits.

Earlier updates

Dec 16, 2026
Dec 15, 2026
All updates