Claude for Small Business is now available

One toggle puts Claude to work in QuickBooks, PayPal, HubSpot, Canva, Docusign, Google Workspace, and Microsoft 365.

Product
Claude
Feature
Plugins
Share
Small Business plugin selected in the list, beside a payroll reply with overdue invoices

Claude for Small Business is now available. It's a package of connectors and ready-to-run workflows for the tools small businesses already depend on: Intuit QuickBooks, PayPal, HubSpot, Canva, Docusign, Google Workspace, and Microsoft 365.

Toggle it on in Claude Cowork, connect your tools, and pick the job, such as planning payroll, closing the month, or chasing invoices. You approve before anything sends, posts, or pays.

A free on-demand course, AI Fluency for Small Business, is available alongside it.

Earlier updates

May 13, 2026
May 12, 2026
May 11, 2026
May 7, 2026
All updates