Claude for Small Business adds 27 integrations

Claude for Small Business now includes 43 workflows and 27 new integrations, including Shopify, Xero, Gusto, and Square.

Product
Claude
Feature
Plugins
Department
Operations
Share
Small Business plugin selected, with Shopify, Gusto and Square connected

Claude for Small Business now includes 43 workflows and 27 more integrations with tools owners already use, including Shopify, Xero, Gusto, Square, Stripe, and Zapier. The workflows take Claude from running the back office to growing the business, built around what owners asked for on the spring tour.

It runs in Claude Cowork: install the plugin, run /smb-onboard, connect your tools, and pick a task. Free workshops in 10 US cities and partner webinars run through the fall.

Earlier updates

Sep 15, 2026
Sep 14, 2026
Sep 11, 2026
Sep 10, 2026
Sep 9, 2026
All updates