Claude for Teachers is free for verified US K-12 educators

Verified teachers get premium Claude capabilities, teaching skills, and curricula mapped to standards in all 50 states.

Product
Claude
Feature
Plugins
Account type
Individual
Share
Teachers page with Plan a lesson and Build a rubric cards, each with Try in chat

If you're a verified K-12 educator in the US, Claude for Teachers is now free. You get premium Claude capabilities, a library of teaching skills, and a link to evidence-based curricula. Training is off for verified teacher accounts.

The Learning Commons connector lets Claude draw on academic standards in all 50 states, down to the smaller learning competencies under each one.

Earlier updates

Jul 14, 2026
Jul 10, 2026
Jul 9, 2026
Jul 8, 2026
Jul 7, 2026
All updates