Claude for Teachers is now available to US K-12 schools and districts

Schools and districts can bring Claude for Teachers to every teacher through a free Enterprise offering.

Product
Claude
Account type
Enterprise
Share
District application form to verify a school district for Claude for Teachers, filled in

US K-12 schools and districts can now bring Claude for Teachers to every teacher through a free Enterprise offering, with single sign-on, role-based access control, domain capture, and a K-12 data processing agreement.

Teachers get the same teaching skills and connection to academic standards in all 50 states, and administrators get the controls they need to roll it out. It's free for qualifying organizations.

Earlier updates

Aug 27, 2026
Aug 26, 2026
Aug 25, 2026
All updates