Dec 16, 2026

Claude for Word now lists its redlines in one place

Claude for Word now lists its edits to a counterparty's markup as tracked changes in one place, so you can accept or reject each one.

Product
Claude
Department
Legal
Related links
Share
Line drawing of an open folded page with one leaf turning, on a peach background

You can now ask Claude for Word to work through a counterparty's markup. In tracked changes mode, each edit Claude makes comes back as a tracked change. The changes are listed in one place, so you review them and accept or reject each one yourself.

The new editing and redlining experience is available in the Claude for Word add-in on Pro, Max, Team, and Enterprise plans.

Earlier updates

Dec 16, 2026
Dec 15, 2026
All updates