Claude Haiku 5.5

Our cheapest, fastest, and most capable small model costs around 75% less to run than Claude Haiku 4.5.

Share
Messages API request with the model set to claude-haiku-5-5, highlighted

Claude Haiku 5.5 (claude-haiku-5-5) is our new small model: cheaper, faster, and more capable than any small model we've shipped before. It is built for high-volume, cost-sensitive work such as summaries, classification, database queries, and subagent tasks.

It costs $0.10 per million input tokens and $0.50 per million output tokens for prompts under 100K tokens, and $0.50 and $2.50 for prompts over 100K tokens. On average it costs around 75% less to run than Claude Haiku 4.5.

The context window is 1M tokens, output runs to 128K tokens, and adaptive thinking works with the effort parameter. You can use it on the Claude API, Claude Platform on AWS, Claude in Amazon Bedrock, Claude on Google Cloud, and Claude in Microsoft Foundry.

Code written for Haiku 4.5 can break:

  • Manual extended thinking (budget_tokens), temperature, top_p, top_k, and assistant message prefill can return a 400 error.
  • computer_20250124 returns a 400 error. Use computer_toolset_20260801 on the Claude API and Google Cloud, or computer_20251124 on Amazon Bedrock.
  • Adaptive thinking is on by default, so a response can begin with thinking blocks.
  • Expect the same text to use more tokens.

Earlier updates

Oct 6, 2026
Oct 5, 2026
Oct 2, 2026
Oct 1, 2026
Sep 30, 2026
All updates