BetaJun 9, 2026

Call Claude from Apple's Foundation Models framework

A new Swift package, in beta, puts Claude behind the same API as Apple's on-device model.

Department
Engineering
Account type
API
Related links
Share
Call Claude from Apple's Foundation Models framework

You can now call Claude from Apple's Foundation Models framework through the same LanguageModelSession API you use for Apple's on-device model.

A new Swift package adds Claude as a server-side LanguageModel, so an app can keep quick, local tasks on the device and hand off when a request needs multi-step reasoning, code generation, web search, or code execution.

The package is in beta and works on iOS 27, iPadOS 27, macOS 27, visionOS 27, and watchOS 27.

Earlier updates

Jun 8, 2026
Jun 2, 2026
Jun 1, 2026
May 29, 2026
May 28, 2026
All updates