Claude in Chrome is now generally available

Claude in Chrome is now out of beta and available on every paid plan.

Product
Claude
Share
Browser with Claude's side panel; Claude matched three invoices to POs and flagged one for review

Claude in Chrome is now out of beta on every paid plan, and Claude can now take actions on its own in the browser instead of needing approval for each one. Give it a multi-step task across tabs and keep the conversation going in the desktop, mobile, and web apps.

A safety classifier validates each action before it's performed, and separate probes screen web content for prompt injection. Enterprise admins control whether Claude in Chrome is on for their organization.

Earlier updates

Aug 25, 2026
Aug 24, 2026
Aug 21, 2026
Aug 20, 2026
Aug 19, 2026
All updates