Claude in Microsoft Foundry is now generally available

Claude models now run hosted on Azure, with Azure authentication, billing, and governance, and a US data zone.

Department
Engineering
Account type
API
Related links
Share

Claude models are now generally available in Microsoft Foundry, hosted on Azure.

You use Claude with the Azure authentication, billing, and governance controls your teams already use, and you can choose where inference is processed, including a US data zone for teams with data residency requirements. Anthropic operates the inference and is the data processor.

To start, Claude Opus 4.8 and Claude Haiku 4.5 are available in the Messages API with core capabilities such as prompt caching and extended thinking. If you need the full set of API features or a model that is not on Azure yet, choose the hosted on Anthropic option, which was previously the Foundry preview.

Earlier updates

Jun 29, 2026
Jun 26, 2026
Jun 25, 2026
Jun 23, 2026
Jun 22, 2026
Jun 18, 2026
All updates