Amazon Bedrock customers in supported regions can now run Claude Managed Agents, in beta, without hosting the agent harness themselves. Some Claude Managed Agents features aren't available on Amazon Bedrock yet. It isn't eligible for zero data retention.
Claude Managed Agents for Amazon Bedrock is now available in beta
Amazon Bedrock customers in supported regions can now run Claude Managed Agents, in beta.
Earlier updates
Claude is now available on Apple Watch
Talk with Claude from your wrist. Claude for Apple Watch is available on all plans.

Claude auto-connect is now generally available
Once an admin turns on auto-connect, members with a matching account connect to supported apps on first use, with no sign-in screen.
Owners can now limit linked GitHub accounts in Claude Code on the web
In Claude Code on the web, Team and Enterprise Owners can now choose which GitHub organizations and personal accounts can be linked to their Claude organization.
Plugins page starts rolling out to Team plans
The Plugins page, one place to find, add, and manage what you add to Claude, is now rolling out to Team plans, with Enterprise plans to follow.
Claude Sonnet 4.5 is now retired
Requests to Claude Sonnet 4.5 on the Claude API now return an error. Move any app that still calls it to Claude Sonnet 5.5.
Projects is now in beta on Team and Enterprise
The new Projects, where Claude runs related work as parallel threads, is now in beta on Team and Enterprise plans.

Claude Mythos 5.2 is now available in AWS GovCloud (US)
U.S. public sector security teams can now apply to work with Claude Mythos 5.2 for cyber defense through Amazon Bedrock in AWS GovCloud (US).
Ask Claude from inside an artifact, now in beta
You can now ask Claude for changes without leaving an artifact, in a beta rolling out to some Pro, Max, and Ultra accounts.