Claude Marketplace is now available

The Claude Marketplace brings connectors and plugins, Claude-powered agents and products, and service partners into one place.

Product
Claude
Feature
Plugins
Share
Claude Marketplace search bar above three groups of partner names in white pills, on a sage green background

Claude Marketplace is now available, putting connectors and plugins, Claude-powered agents and products, and service partners in one place.

Choose from more than 2,000 connectors and plugins, and use a portion of your committed Anthropic spend on agents and products from companies like CrowdStrike, Cursor, Harvey, and Snowflake.

If you build on Claude, you can list a connector or plugin built on MCP and Agent Skills, apply to list a Claude-powered product, or join the Claude Partner Network to appear as a service partner.

Earlier updates

Sep 22, 2026
Sep 18, 2026
Sep 17, 2026
All updates