BetaNov 12, 2026

Claude Meetings is now available in beta

Claude writes notes, answers questions, and builds docs live with your team when you add it to a Google Meet call.

Product
Claude
Account type
TeamEnterprise
Related links
Share
Meeting notes doc with Claude's action items beside Claude's Google Meet call tile

Claude Meetings is now in beta, rolling out on Team and Enterprise plans. Claude joins Google Meet calls as a visible participant and writes the notes and action items, so no one on the call has to.

On Team plans, Claude Meetings and joining calls with outside guests are on by default, and an Owner can turn either off. On Enterprise plans, an Owner turns each one on. On calls with outside guests, Claude takes notes but doesn't reply in the call chat.

While it's in beta, Claude Meetings isn't available to some organizations, including those with zero data retention (ZDR), a HIPAA-ready configuration, or customer-managed encryption keys (CMEK).

Before you add Claude or turn on auto-join, make sure everyone on your calls is okay with being transcribed.

Earlier updates

Nov 12, 2026
Nov 10, 2026
All updates