Claude Models on Google Cloud is now available

The Claude API, operated by Anthropic, with Google Cloud IAM for access and Google Cloud Marketplace for billing.

Department
Engineering
Account type
API
Share

Claude Models on Google Cloud (Anthropic managed) is now available. It's the Claude API, run by Anthropic and reached through your Google Cloud project.

If your team already runs on Google Cloud, you use Claude through the access and billing you have: Google Cloud IAM controls access, and Google Cloud Marketplace handles billing. Fast mode is available for Claude Opus 5.5 there.

Subscribing to the Marketplace listing creates a separate Anthropic organization for your project, apart from any your company already has. If you have a discount, talk to your account representative before you start.

Earlier updates

Oct 21, 2026
Oct 20, 2026
All updates