Claude Motion is now generally available

Claude Motion is now generally available on Team and Enterprise plans: animate your charts, text, shapes, and images, then change any word, number, or timing.

Product
Claude
Feature
Artifacts
Account type
EnterpriseTeam
Share

Claude Motion is now out of beta and generally available on Team and Enterprise plans. You can turn your own charts, text, shapes, and images into animations that Claude writes as code, so you can edit any word, number, or timing.

On Enterprise plans, Claude Motion turns on by default on January 6 for eligible organizations that haven't chosen a setting.

See the Help Center to get started.

Earlier updates

Dec 17, 2026

Dictate with quick write

Quick write, now rolling out in beta, lets you dictate with Claude in other apps on macOS, Windows, and Linux (X11), and what you say is typed where your cursor is.

A dictation bar listening below an email draft, with typed words ending at a blue text cursor
Dec 16, 2026
All updates