Nov 30, 2026

Claude Mythos 5.2 is now available in AWS GovCloud (US)

U.S. public sector security teams can now apply to work with Claude Mythos 5.2 for cyber defense through Amazon Bedrock in AWS GovCloud (US).

Department
Security
Related links
Share

Eligible, verified U.S. public sector security teams can now work with Claude Mythos 5.2, our most advanced cybersecurity model, to find and fix vulnerabilities through Amazon Bedrock in AWS GovCloud (US). To start, your account owner or admin applies for your team through Anthropic's Cyber Verification Program.

Claude Opus 5.5 and Claude Sonnet 5.5 are already generally available in AWS GovCloud (US), and verification adjusts their cyber safeguards so your team can do more security work with them.

Earlier updates

Nov 30, 2026
Nov 24, 2026
All updates