BetaAug 21, 2026

Claude Mythos 5 is now available in Claude Security

Claude Mythos 5 is now available in Claude Security, and it's coming soon to partners' cyber defense tools.

Department
Security
Account type
Enterprise
Share

Security teams on Claude Enterprise plans can now use Claude Mythos 5 in Claude Security, in public beta. Mythos 5 is also coming soon to partners' cyber defense tools, so teams can work where they already do.

We're also launching a $35M fund to help secure open-source software, and sharing plans to expand our Cyber Verification Program.

Earlier updates

Aug 20, 2026
Aug 19, 2026
Aug 18, 2026
All updates