DeprecatedAug 5, 2026

Claude Opus 4.1 is now retired

Requests to Claude Opus 4.1 on the Claude API now return an error.

Department
Engineering
Account type
API
Related links
Share

Claude Opus 4.1 is now retired, and requests to claude-opus-4-1-20250805 on the Claude API return an error. Any application still calling it needs a different model ID, and we recommend Claude Opus 5.

Researchers can request ongoing access through the External Researcher Access Program.

Earlier updates

Aug 5, 2026
Aug 3, 2026
Jul 28, 2026
Jul 24, 2026
Jul 23, 2026
All updates