DeprecatedNov 23, 2026

Claude Opus 4.5 is now deprecated

Move apps that call Claude Opus 4.5 to a newer model before it retires: January 22, 2027 on the Claude API, Claude Platform on AWS, Claude Models on Google Cloud (Anthropic managed), and Microsoft Foundry. AWS lists May 23, 2027 for Amazon Bedrock.

Department
Engineering
Account type
API
Related links
Share

Claude Opus 4.5 is now deprecated and retires on the Claude API, Claude Platform on AWS, Claude Models on Google Cloud (Anthropic managed), and Microsoft Foundry on January 22, 2027. AWS lists May 23, 2027 for Amazon Bedrock.

Claude Models on Google Cloud (Google managed) and Amazon Bedrock set their own schedules, so dates there can differ.

Once Opus 4.5 retires on a platform, requests to it there fail. Change Claude Opus 4.5 anywhere you've set it, and ask your administrator to change any model they set.

On the Claude API, change the model in your requests from claude-opus-4-5-20251101 to claude-opus-5-5. Other platforms use their own model IDs. The migration guide lists the other changes to test before retirement.

Earlier updates

Nov 23, 2026
Nov 20, 2026
All updates