Claude Opus 4.8

Claude Opus 4.8 improves on Opus 4.7 in coding, agentic work, reasoning, and knowledge work, at the same price.

Share

Claude Opus 4.8 (claude-opus-4-8) is a step up from Opus 4.7 in coding, reasoning, agentic skills, and practical knowledge work. Pricing is unchanged at $5 per million input tokens and $25 per million output tokens.

For developers:

  • The context window is 1M tokens by default on the Claude API, Amazon Bedrock, and Google Cloud, and 200K on Microsoft Foundry. Output runs to 128K tokens.
  • The effort parameter defaults to high on every surface, including Claude Code and the Messages API.
  • The minimum cacheable prompt length drops to 1,024 tokens.
  • As on Opus 4.7, a non-default temperature, top_p, or top_k gets a 400 error.

In claude.ai and Cowork, a new control next to the model selector lets you choose how much effort Claude puts into a response. It is available on all plans.

Earlier updates

May 27, 2026
May 21, 2026
May 19, 2026
May 13, 2026
May 12, 2026
All updates