Claude Opus 5

Claude Opus 5 comes close to Claude Fable 5 at half the price, costs the same as Opus 4.8, and is the new default on Max.

Share
Chart of reasoning pass rate: Opus 5 above Fable 5 and Opus 4.8 at the same cost per task

Claude Opus 5 (claude-opus-5) is thoughtful and proactive, and it gets close to the frontier intelligence of Claude Fable 5 for half the price.

At $5 per million input tokens and $25 per million output tokens, it costs the same as Claude Opus 4.8. It is the new default model on Claude Max and the strongest model on Claude Pro.

For developers:

  • A 1M token context window, which is both the default and the maximum, and 128K max output tokens.
  • Thinking is on by default and can be turned off only up to effort high. At xhigh or max, thinking: {"type": "disabled"} fails with a 400 error, which breaks code written for Opus 4.8.
  • Effort is the main control, with the full ladder of low, medium, high, xhigh, and max.

You can use Opus 5 on the Claude API, Claude Platform on AWS, Claude in Amazon Bedrock, Claude on Google Cloud, and Claude in Microsoft Foundry.

Earlier updates

Jul 23, 2026
Jul 22, 2026
Jul 21, 2026
Jul 16, 2026
Jul 14, 2026
All updates