Claude Opus 5.5

Claude Opus 5.5 performs at the level of Claude Fable 5.1 on most work and costs about 40% less to run than Opus 5.

Share

Claude Opus 5.5, the first model in the Claude 5.5 family, performs at the level of Claude Fable 5.1 on most work and costs about 40% less to run than Opus 5 on typical workloads.

Input and output are $4 and $20 per million tokens, 20% less than Opus 5, cache reads drop 60% to $0.20, and it generates output more than 30% faster.

It has a 1M token context window by default, 128K max output tokens, and always-on adaptive thinking, on the Claude API, Amazon Bedrock, Claude Platform on AWS, Google Cloud, and Microsoft Foundry.

Five-hour usage limits are now higher on Pro, Max, Team, and seat-based Enterprise plans, and fast mode (research preview) runs up to 2.5x faster in Claude Code and on the Claude Platform at $8 / $40 per million tokens.

  • Thinking can't be turned off: omit the thinking field and set depth with effort
  • tool_choice types any and tool return a 400 error; use auto with strict tool use
  • On the Claude API and Google Cloud, computer use needs the computer_toolset_20260801 toolset
  • In Claude Code, Pro and Team Standard plans now default to Opus

Earlier updates

Sep 18, 2026
Sep 17, 2026
Sep 16, 2026
All updates