Claude Opus 5.6 and Claude Sonnet 5.6

Claude Opus 5.6 and Claude Sonnet 5.6, smarter models for everyday coding and professional work, are now available.

Related links
Share
Claude Opus 5.6 over a green beetle shell, beside Claude Sonnet 5.6 over white leaf veins on blue

Claude Opus 5.6 and Claude Sonnet 5.6 are now available, and they improve on Opus 5.5 and Sonnet 5.5 in coding and professional work.

Opus 5.6 can work for hours with little steering on complex jobs, like auditing a large codebase or tracing an outage to its root cause. It's also better at understanding charts, diagrams, and 3D designs. Sonnet 5.6 is built for everyday coding and professional work, for high-volume tasks like fixing bugs, drafting reports, and filling in forms.

You can use both in the Claude apps and Claude Code on paid plans, and Sonnet 5.6 in the Claude apps on the Free plan. On Enterprise, they're off by default, and an owner can turn them on in Organization settings > Models. On January 5, Enterprise access and defaults update based on your current settings, unless an owner opts out first. Both are also available on AWS, Google Cloud, and Microsoft Foundry.

On the Claude Platform, use claude-opus-5-6 and claude-sonnet-5-6, at the same input and output token prices as the 5.5 models. On both, structured outputs no longer guarantee a schema match and thinking summaries no longer stream. Thinking is now always on in Sonnet 5.6.

Opus 5.6 is available with Zero Data Retention (ZDR) for eligible enterprise customers on the Claude Platform or through cloud platforms that have a relationship with Anthropic or our partners.

Earlier updates

Dec 21, 2026
Dec 19, 2026

Also shipped this week: December 14–18

Developers can now use the keyboard to select text and open links in Claude Code's fullscreen mode and bring back older messages in VS Code, and admins can set up company sign-in for Claude Code through their LLM gateway.

Dec 18, 2026
All updates