Dec 21, 2026

Claude Opus 5.6 requires data retention by default

If you have zero data retention (ZDR), check whether you're eligible to keep it before switching.

Department
Engineering
Account type
API
Share
Messages API call to claude-opus-5-6, with a comment that it requires data retention by default

Claude Opus 5.6 requires data retention by default, whether you use it directly from Anthropic or through a cloud provider. On the Claude API, if you have ZDR and aren't eligible to use it with Opus 5.6, requests return an error until you turn retention on.

Earlier updates

Dec 21, 2026
Dec 19, 2026

Also shipped this week: December 14–18

Developers can now use the keyboard to select text and open links in Claude Code's fullscreen mode and bring back older messages in VS Code, and admins can set up company sign-in for Claude Code through their LLM gateway.

Dec 18, 2026
All updates