Claude Platform on AWS is now generally available

Get the full set of Claude Platform features with AWS authentication, billing, and commitment retirement.

Department
Engineering
Account type
API
Related links
Share

AWS customers can now use the full Claude Platform through AWS. You authenticate with AWS IAM, audit with CloudTrail, and pay on a single AWS invoice that counts toward your existing commitments.

That covers the Messages, Files, and Message Batches APIs, Claude Managed Agents, Agent Skills, tool use, and code execution. New features and betas arrive the same day they reach the Claude API.

Claude on Amazon Bedrock remains available. The difference is who runs the service: Claude Platform on AWS runs on infrastructure Anthropic manages, while on Bedrock AWS is the data processor.

Earlier updates

May 7, 2026
May 6, 2026
May 5, 2026
May 4, 2026
Apr 30, 2026
Apr 28, 2026
All updates