Test whether a change made a plugin better or worse with claude plugin eval

The claude plugin eval command runs a plugin's eval suite against Claude Code and returns scored, reproducible results as JSON and an HTML report.

Feature
Plugins
Surface
CLI
Department
Engineering
Related links
Share
Terminal running claude plugin eval: one case scores 1.00 with plugin, 0.33 without

claude plugin eval runs a plugin's eval suite against Claude Code and returns scored, reproducible results as JSON and an HTML report, so you can now tell whether a change made a plugin better or worse before you ship it. Run claude plugin eval --help to see the options.

Earlier updates

Sep 10, 2026
Sep 9, 2026
Sep 8, 2026
Sep 4, 2026
Sep 3, 2026
All updates