BetaDec 15, 2026

Claude profiles now available on Max plans

Claude profiles and usernames, in beta, now come with Max plans as well as Ultra, so Max subscribers can set up their own profile.

Product
Claude
Feature
Artifacts
Account type
Individual
Share
Claude profile page for Your Name, @username, with a faded photo and a trip planner, on peach

Max plans now include Claude profiles and usernames, so you can pick a unique @name and share your artifacts on your own profile, at a link like claude.ai/u/your-username. To start, select your name or initials at the bottom left of claude.ai, then select Create Claude profile.

Claude profiles and usernames are in beta on Max and Ultra plans.

Create your profile.

Earlier updates

Dec 15, 2026
Dec 14, 2026
All updates