BetaNov 30, 2026

Projects is now in beta on Team and Enterprise

The new Projects, where Claude runs related work as parallel threads, is now in beta on Team and Enterprise plans.

Feature
Projects
Department
IT and admins
Share
Claude replies to one launch ask by starting three threads in a project

Claude projects are in beta on Team and Enterprise plans. Send Claude related work in one conversation, and Claude splits it into threads, runs them in parallel, and tells you what needs your input. Set the project's instructions once, and every thread starts with them.

An Owner can turn on Projects in Organization settings > Projects.

Projects works on web, desktop, and mobile for eligible organizations, and your existing projects stay. The admin Help Center article covers eligibility and setup.

Earlier updates

Nov 24, 2026
All updates