Work with your Gmail attachments in Claude

With the Gmail connector, Claude can now download a file attached to an email, such as a PDF or Office file, and work with it.

Product
Claude
Feature
Plugins
Share
Claude chat: a Gmail attachment download tool row, then a summary of a lease PDF

Claude can now download a file attached to one of your emails, like a PDF or Office file, through the Gmail connector, then read or work with it. This works on Pro, Max, Ultra, Team, and Enterprise plans.

To start, connect Gmail on the Connectors page in Claude and ask about an attachment. In chat, code execution and file creation need to be on, and on Team and Enterprise plans, an Owner or Primary Owner enables the connector first.

Opening attachments isn't available in every organization, or when an organization sets reading email to need approval or blocks it.

Earlier updates

Nov 12, 2026
Nov 10, 2026
All updates