Claude now saves files to SharePoint and OneDrive faster

When Claude saves to SharePoint or OneDrive, the Claude app can now supply the file's contents instead of Claude typing them out, so saves finish sooner.

Product
Claude
Feature
Plugins
Account type
TeamEnterprise
Related links
Share

When Claude saves to SharePoint and OneDrive, the Claude app can now supply the file's contents, so Claude doesn't have to write them all out and saves finish sooner. Saves still go through the connector's write tools.

Faster file saving is generally available for eligible organizations on Team and Enterprise plans.

Earlier updates

Dec 1, 2026
Nov 30, 2026
All updates