BetaJun 30, 2026

Claude Science is now available in beta

A new app brings together the tools researchers use most, produces auditable artifacts, and runs jobs on your compute.

Related links
Share
Claude Science, a workbench for scientists, is in beta

Claude Science, a new app for research work, is now available in beta. It integrates the tools and packages researchers use most, produces auditable artifacts, and gives you flexible access to computing resources.

For large analyses, Claude drafts a plan, asks before it reaches new resources, and submits the job to the compute your lab already uses: your own HPC cluster over SSH, or your Modal account.

The beta is on macOS and Linux for Pro, Max, Team, and Enterprise plans. On Team and Enterprise, an admin has to enable it.

Earlier updates

Jun 29, 2026
Jun 26, 2026
Jun 25, 2026
Jun 23, 2026
Jun 22, 2026
Jun 18, 2026
All updates