BetaDec 2, 2026

Access to Claude Science is moving into Claude

Access to Claude Science (beta) is rolling out inside Claude, on the web and in the Claude desktop app. Access via the standalone Claude Science app will close.

Department
Data science
Share

Access to Claude Science is moving into Claude on the web and desktop app, once you add the Claude Science plugin. This change is rolling out to Pro, Max, and Ultra plans first with Team and Enterprise plans to follow.

Prior work from the standalone Claude Science app stays on the computer or device where you used the app. Chats, projects, and artifacts from the standalone app don't move into Claude on their own, so you choose what to copy over to Claude (your admin may need to turn this on). The originals stay where they are. Learn more.

Existing users of the standalone app can continue using it where it's installed until December 16, 2026, or January 8, 2027 on Enterprise plans. After that, you can use Claude Science once it's available to you in Claude.

Update, December 15: Claude Science is now also available in Claude on eligible Team and Enterprise plans, once an Owner turns it on. See the blog post for more details.

Earlier updates

Dec 2, 2026
Dec 1, 2026
All updates