BetaOct 21, 2026

Claude Security keeps scanning as your code changes

It now follows your repositories, tracks findings until they are fixed, and connects to your tools by API and MCP.

Department
Security
Account type
Enterprise
Share
Claude Security Activity tab watching for changes, beside the Claude sidebar with Security selected

Claude Security no longer waits for someone to start a scan. It follows your repositories as the code changes and stays on each finding until it is fixed. The context your team adds helps it decide what matters.

Findings reach your tools through an API, and Claude Security is available as an MCP connector in claude.ai and Claude Code. With the new role-based access controls, admins choose who may create projects, who may view them, and who may triage findings.

This version is in public beta for Claude Enterprise customers, and admins enable it in the admin console. Organizations receive up to $25,000 in free usage credits each month for two months, for usage through December 31, 2026. See the full terms.

Earlier updates

Oct 21, 2026
Oct 20, 2026
Oct 19, 2026
All updates