BetaJul 22, 2026

Vulnerability scanning in Claude Code

Claude Security now runs in Claude Code as a beta plugin that finds and verifies vulnerabilities, then drafts patches for you to apply.

Feature
Plugins
Share
Claude Code terminal: /claude-security finds a verified SQL injection and writes a patch

Claude Security now runs in Claude Code as a plugin, in beta for all Claude Code users in the terminal, the VS Code extension, and the desktop app. You can check a whole codebase or only your changes before you commit, and the plugin works on any repository you can clone.

The plugin maps your repository, sends agents to look for vulnerabilities, and has separate agents verify each finding. It can also draft fixes as patch files that you review and apply yourself. Each scan counts toward your usage.

To start, install claude-security from the official Anthropic marketplace through /plugin, then run /claude-security.

Earlier updates

Jul 22, 2026
Jul 21, 2026
Jul 16, 2026
Jul 14, 2026
All updates