BetaNov 24, 2026

Claude Security plugin triages findings

The Claude Security plugin for Claude Code now triages findings you already have, analyzes a repository's attack surface, and reviews pull requests in GitHub Actions, in beta.

Feature
Plugins
Related links
Share

The Claude Security plugin for Claude Code now triages a findings list you already have. It takes findings from your existing scanners as a SARIF file, checks each one, and returns the ones it judges valid, in fix order. Check what it rejects, and use only a list from a source you trust.

The plugin now analyzes a repository's attack surface, and it also reviews pull requests in GitHub Actions. Pull request review runs through the plugin's GitHub Action, which needs a GitHub-hosted Linux runner on GitHub.com and Claude API access or a third-party provider. It can't sign in with a Claude subscription.

Use pull request review only in a repository where you trust everyone who can push, because text or code in a pull request can steer the scan, have it run that code, and use the job's credential. In a public repository, its results can disclose a live vulnerability.

By default, the GitHub Action's job fails on pull requests from forks. With the sample workflow, Dependabot pull requests pass with no scan, and so do draft pull requests from a branch of your repository until they're marked ready for review. You review and apply any suggested patch or fix yourself.

The plugin runs on a paid plan, the Claude API, Amazon Bedrock, Google Cloud's Agent Platform, or Microsoft Foundry. On Pro, turn on dynamic workflows in /config before you use it.

To install the plugin, run /plugin install claude-security@claude-plugins-official in Claude Code, as the Claude Security plugin docs show. For pull request review, add the workflow file to your repository. Each run of triage or attack surface analysis counts toward your usage, and pull request review counts toward the account that owns the job's credential.

Earlier updates

Nov 24, 2026
Nov 23, 2026
All updates