BetaApr 30, 2026

Claude Security is now available in public beta for Enterprise

Scan your code for vulnerabilities and get proposed fixes, now open to every Claude Enterprise organization.

Department
Security
Account type
Enterprise
Share
Claude Security finding page with Critical severity, what Claude found and how to fix

Claude Security is now available in public beta for Enterprise. It scans your codebases for vulnerabilities and drafts targeted patches for what it finds, so your team gets a proposed fix to review along with each finding.

After a limited research preview under the name Claude Code Security, it's open to all Claude Enterprise customers, and admins turn it on in the admin console.

Earlier updates

Apr 28, 2026
Apr 23, 2026