BetaNov 10, 2026

Claude Sheets is now available in beta

Claude builds a spreadsheet from a prompt, with tabs and formulas, and you, your team, and Claude edit it together.

Product
Claude
Feature
Artifacts
Share
The Order ahead pilot sheet in Claude, with shops, owners, status and minutes saved

Claude Sheets is now available in beta. Ask for a campaign tracker or a hiring budget, and Claude can build it as a spreadsheet with tabs, formulas, formatting, and drop-downs.

Claude edits in the cells and outlines each change so you can follow what it did. Share the sheet, and your team can work on it with you and Claude.

The spreadsheet functions are simple for now. When you need all of Excel, export to .xlsx or CSV or use Claude for Excel, and you can also carry on in tools including Airtable, Asana, monday.com, and Smartsheet.

It's on all paid plans, on web, desktop, and mobile. It's on by default on Team plans and off on Enterprise plans until an admin turns it on in Organization settings > Artifacts.

Earlier updates

Nov 10, 2026
Nov 9, 2026
Nov 6, 2026
Nov 5, 2026
All updates