Claude Sheets is now generally available

Ask for a tracker, budget, or financial model, and Claude builds a working sheet that you, your team, and Claude can edit together.

Product
Claude
Feature
Artifacts
Share
Recruiting tracker in Claude Sheets with stage dropdowns, people chips and a stacked bar chart

Claude Sheets is now generally available and rolling out on all plans, including Free. Ask Claude for a tracker, budget, or model in any chat, and you get a spreadsheet with tabs and formulas that you and your team can keep editing with Claude.

You can now also use:

  • Connected sheets: Fill a tab from a connector, then refresh it with a click instead of exporting the data again.
  • Dynamic sheets: Test scenarios in a model by moving sliders, and trace any number back to its formula.
  • Custom visuals: Describe a chart, and get it right on the grid.
  • Walkthroughs: Get a step-by-step tour of a large sheet from Claude.

Claude Data can now read data in Claude Sheets.

You also get pivot tables, filter views, more functions, and room for larger sheets.

On Enterprise plans, Claude Sheets turns on by default on January 6 for eligible organizations that haven't chosen a setting. The Help Center lists which organizations can use it.

Earlier updates

Dec 17, 2026

Dictate with quick write

Quick write, now rolling out in beta, lets you dictate with Claude in other apps on macOS, Windows, and Linux (X11), and what you say is typed where your cursor is.

A dictation bar listening below an email draft, with typed words ending at a blue text cursor
Dec 16, 2026
All updates