BetaNov 23, 2026

Claude Ship is now available in beta

Claude Ship is now available for GitHub repositories on Team and Enterprise plans. It brings together Code Review, which is already generally available, with PR Steward and Claude Approvals, both in public beta.

Department
Engineering
Account type
TeamEnterprise
Related links
Share
Flow of a pull request through review, fix, and approve until it is ready to merge

Claude Ship is now available for GitHub repositories on Team and Enterprise plans. It is made up of Code Review, which is already generally available, and two new agents in public beta: PR Steward and Claude Approvals.

PR Steward works on failing checks, merge conflicts, and review feedback, and is designed not to approve or merge pull requests. Claude Approvals applies an approval policy your team writes as a file in the repository, and is designed to approve only the changes that policy allows.

An admin turns on Code Review and PR Steward by repository in organization settings. Claude Approvals starts when a policy file is merged to the default branch, and an Owner can turn it off. You can start in observe mode, which reports what your policy would decide. Your settings and GitHub branch rules determine what merges, and a change can merge without a person's review if your policy and rules allow it.

The agents are billed on tokens through usage credits, separately from your plan's included usage, including in observe mode. PR Steward has no spend limit of its own until you set one. A policy can start billed reviews even where Code Review is off, and turning off usage credits doesn't stop an agent that's on.

The agents aren't available to organizations with zero data retention, the HIPAA configuration, or customer-managed encryption keys, and organizations with FERPA or Access Transparency settings can't start Claude Approvals.

You can also run the new /ship command, rolling out in Claude Code. When a change is finished, Claude opens the pull request, reviews it, and works on feedback and failing checks while your session stays open. Monitoring isn't available on native Windows. This counts as regular Claude Code usage.

Earlier updates

Nov 23, 2026
Nov 20, 2026
All updates