DeprecatedSep 30, 2026

Claude Sonnet 4.5 retires on November 30

Claude Sonnet 4.5 is deprecated and retires on the Claude API on November 30, 2026.

Department
Engineering
Account type
API
Related links
Share

Claude Sonnet 4.5 (claude-sonnet-4-5-20250929) retires on the Claude API on November 30, 2026, and applications still calling it need to change before then to keep working.

We recommend moving to Claude Sonnet 5.5. The migration guide has a checklist for each starting model, and anyone affected hears from us by email.

Earlier updates

Sep 29, 2026
Sep 28, 2026
Sep 25, 2026
Sep 24, 2026
Sep 23, 2026
All updates