DeprecatedNov 30, 2026

Claude Sonnet 4.5 is now retired

Requests to Claude Sonnet 4.5 on the Claude API now return an error. Move any app that still calls it to Claude Sonnet 5.5.

Department
Engineering
Account type
API
Related links
Share

Claude Sonnet 4.5 is now retired on the Claude API. Calls to claude-sonnet-4-5-20250929 or claude-sonnet-4-5 return an error, so any app that still uses either ID stops working until you change it.

We recommend Claude Sonnet 5.5. Change the model in your requests to claude-sonnet-5-5, and follow the migration guide for the other changes to make.

Amazon Bedrock and Claude Models on Google Cloud (Google managed) set their own schedules, so dates there can differ.

Earlier updates

Nov 30, 2026
Nov 24, 2026
All updates