DeprecatedNov 24, 2026

Claude Sonnet 4.6 leaves the model selector December 8

Claude Sonnet 4.6 leaves the model selector on Free, Pro, Max, and Ultra plans on December 8. Switch your chats to Claude Sonnet 5.5 before then.

Product
Claude
Related links
Share

On December 8, 2026, Claude Sonnet 4.6 leaves the model selector in chat and Claude Cowork on Free, Pro, Max, and Ultra plans, including in Claude Desktop and Claude Mobile. Nothing is deleted. From that day, your Sonnet 4.6 chats start moving to Claude Sonnet 5.5 or your default model as you continue them.

Some chats, tasks, and scheduled tasks won't switch on their own, so pick Sonnet 5.5 in each one before December 8.

Claude Code, Team and Enterprise plans, and the Claude API aren't part of this change.

Earlier updates

Nov 24, 2026
Nov 23, 2026
All updates