Claude Sonnet 5

Our most agentic Sonnet yet comes close to Claude Opus 4.8 at a lower price, and is the default on Free and Pro.

Share
Chart of agentic search pass rate by cost: Sonnet 5 in some cases matches Opus 4.8

Claude Sonnet 5 (claude-sonnet-5) is the most agentic Sonnet model yet, with substantial gains over Sonnet 4.6 in reasoning, tool use, coding, and knowledge work.

Its performance is close to Claude Opus 4.8 at a lower price. It launches at introductory pricing of $2 per million input tokens and $10 per million output tokens through August 31.

It is available on all plans. It is the default model on Free and Pro, and Max, Team, and Enterprise users can select it.

If you are migrating from Sonnet 4.6:

  • Sonnet 5 has a 1M token context window and 128K max output tokens.
  • Adaptive thinking is on by default.
  • Manual extended thinking with budget_tokens is removed and returns a 400 error.
  • Non-default temperature, top_p, or top_k values return a 400 error.
  • A new tokenizer produces about 30% more tokens for the same text.

Earlier updates

Jun 30, 2026
Jun 29, 2026
Jun 26, 2026
Jun 25, 2026
Jun 23, 2026
Jun 22, 2026
Jun 18, 2026
All updates