Claude Sonnet 5.5

Claude Sonnet 5.5, the second model in the Claude 5.5 family, is a faster, lower-cost complement to Claude Opus 5.5.

Share
Messages API call in Python with the model set to claude-sonnet-5-5, highlighted

Claude Sonnet 5.5, the second model in the Claude 5.5 family, is a faster, lower-cost complement to Claude Opus 5.5.

It's a clear upgrade over Sonnet 5, generates output more than 30% faster, and costs up to 30% less for most work at the same price: $2 / $10 per million tokens, with $0.20 cache reads.

It's strongest at well-scoped everyday tasks, fixing bugs, and polished documents, slides, and spreadsheets, and it's the first Sonnet model to launch with cyber safeguards and fallbacks like those we've developed for our most capable models. It's on the Claude API, Amazon Bedrock, Claude Platform on AWS, Google Cloud, and Microsoft Foundry.

  • To turn off up-front thinking, send thinking: {"type": "between_tools"} instead of disabled, at high effort or below
  • tool_choice types any and tool return a 400 error
  • Thinking blocks can be sent back only from the account that produced them, or a linked account

Earlier updates

Sep 25, 2026
Sep 24, 2026
Sep 23, 2026
Sep 22, 2026
All updates