Dec 21, 2026

Thinking is always on in Claude Sonnet 5.6

Claude Sonnet 5.6 always has thinking on, so update any requests that skip up-front thinking before you switch.

Department
Engineering
Account type
API
Related links
Share
Messages API call to claude-sonnet-5-6, with a comment that thinking is always on

Thinking can't be turned off on Claude Sonnet 5.6, which is a breaking change from Claude Sonnet 5.5. Requests that set thinking.type to between_tools return a 400 error on Sonnet 5.6.

If your app uses that setting, set thinking.type to adaptive before you switch to Sonnet 5.6. Claude then decides how much to reason before it answers. Thinking is billed as output tokens, so choose a lower effort level with output_config.effort if you want to use fewer.

Earlier updates

Dec 21, 2026
Dec 19, 2026

Also shipped this week: December 14–18

Developers can now use the keyboard to select text and open links in Claude Code's fullscreen mode and bring back older messages in VS Code, and admins can set up company sign-in for Claude Code through their LLM gateway.

Dec 18, 2026
All updates