Aug 10, 2026

Claude Sonnet 5 introductory pricing is now the standard price

Claude Sonnet 5 stays at $2 per million input tokens and $10 per million output tokens.

Department
Engineering
Account type
API
Related links
Share

Claude Sonnet 5 will stay at $2 per million input tokens and $10 per million output tokens. You can keep building on it at the price you have today.

Earlier updates

Aug 7, 2026
Aug 6, 2026
Aug 5, 2026
Aug 3, 2026
All updates