Oct 6, 2026

Claude Startups expands member benefits

Claude Startups members can now get a free year of the Claude Team plan, API credit, partner offers, and office hours.

Account type
TeamAPI
Share

Claude Startups members can now get a free year of the Claude Team plan (up to five Premium seats, for companies new to Team), a one-time $1,000 credit for the first-party Claude API through the Claude Console, up to $45,000 in discounts and credits from partners in the new Claude Startup Stack, and virtual office hours with Anthropic's Applied AI team.

Update, October 13, 2026: Our current cohort is now full, and we're not accepting new applications right now. Read the announcement

Earlier updates

Oct 6, 2026
Oct 5, 2026
Oct 2, 2026
Oct 1, 2026
Sep 30, 2026
Sep 29, 2026
All updates