BetaOct 20, 2026

Set up Claude for a public Slack channel before it joins

Search for any public channel in Claude Tag's admin settings and set Claude up for it before it joins.

Surface
Slack
Department
IT and admins
Account type
TeamEnterprise
Share

You can now set up Claude for a public Slack channel before it joins. Search for the channel in Claude Tag's admin settings, even if Claude hasn't joined it yet. The settings apply once someone adds Claude in Slack.

In large organizations, plugin, skill, and bundle edits on the admin pages also work while the channel list is still loading.

Earlier updates

Oct 20, 2026
Oct 19, 2026
Oct 15, 2026
All updates