BetaOct 23, 2026

Claude Tag API is now available to manage Slack settings from code

New endpoints for Claude Enterprise let you read and change Claude Tag settings on channels and workspaces. In beta.

Surface
Slack
Department
IT and admins
Account type
Enterprise
Share
Stack of Claude Tag channel rows with setup statuses beside a Manage Claude Tag headline, on green

You can now manage Claude Tag from your own systems with the Claude Tag API. Turn Claude on channel by channel from an approval workflow, keep your configuration in version control, or audit what applies in every Slack channel, including where each setting comes from.

The /v1/organizations/claude_tag/ endpoints are in beta for Claude Enterprise, with the experimental-claude-tag-2026-10-21 header. Your Primary Owner creates an Admin API key in claude.ai with the read:claude_tag or write:claude_tag scope. It isn't currently available to Claude Console organizations.

Earlier updates

Oct 22, 2026
Oct 21, 2026
Oct 20, 2026
All updates