BetaJun 23, 2026

Claude Tag is now available in beta

Team and Enterprise customers can tag @Claude in Slack channels and delegate work to it. Now in beta.

Surface
Slack
Account type
TeamEnterprise
Share
Claude Tag brings Claude into Slack as a teammate

Claude Tag is now available in beta, a new way for teams to work with Claude, starting in Slack. Give Claude access to the channels you choose and connect it to your tools, data, and codebases.

Then anyone in the channel can tag @Claude and delegate a task while they get on with other work. Claude remembers relevant context from the channels it is in and can plan tasks for later.

Claude Tag is in beta for Team and Enterprise customers. Admins pair it with a Slack workspace, grant access to tools, and set a monthly spend limit. It replaces the existing Claude in Slack app, and admins can opt in to migrate within 30 days.

Earlier updates

Jun 22, 2026
Jun 18, 2026
Jun 17, 2026
Jun 15, 2026
All updates