BetaOct 2, 2026

Claude Tag now works in group DMs

You can now add Claude to a Slack group DM and share a task with a few people without creating a channel.

Surface
Slack
Account type
TeamEnterprise
Related links
Share
Group DM with Mila, Theo and Claude: Theo asks @Claude for an offsite agenda and Claude replies with a draft

Claude Tag now works in Slack group DMs, so a few people can share a task with Claude without creating a channel. To start, add Claude as one of the people when you create the group DM, then mention @Claude with your request.

Claude reads every top-level message in the group DM and may reply without a mention.

The work bills to your organization, not your seat.

Claude Tag is in beta on Team and Enterprise plans. The docs cover access and settings.

Earlier updates

Oct 1, 2026
Sep 30, 2026
Sep 29, 2026
Sep 28, 2026
Sep 25, 2026
Sep 24, 2026
All updates