Claude Tag in Slack is now generally available

Claude Tag in Slack is now generally available on Team and Enterprise plans, so people can tag Claude in a channel it's been added to and hand it work.

Surface
Slack
Account type
TeamEnterprise
Share
Slack thread: Mila tags @Claude for a feedback summary, and Claude replies with three top themes

Claude Tag in Slack is now generally available after its public beta. Once a Claude organization Owner sets it up, people in a Slack channel Claude has been added to can tag Claude into a problem and hand it work.

Tag @Claude on a request in a thread, and Claude posts a checklist there, keeps it updated, and shares the result in the thread.

Available on Team and Enterprise plans.

Earlier updates

Dec 8, 2026
Dec 7, 2026
Dec 4, 2026
Dec 3, 2026
Dec 2, 2026
All updates