BetaSep 24, 2026

Use your own connectors with Claude Tag in channels

Claude Tag (beta) can now use your own connectors, like your calendar, your drive, or your accounts in the CRM, for a request you make in a Slack channel.

Feature
Plugins
Surface
Slack
Account type
Team
Related links
Share
Claude Tag can use your own connectors in channels

Claude Tag (beta) can now use your own connectors, like your calendar, your drive, or your accounts in the CRM, for a request you make in a Slack channel. Nobody else can use them.

When a request of yours needs one of your connectors, Claude asks you the first time, then uses it in the thread. Rolling out now on Team plans, with Enterprise to follow.

You choose how results are checked: review each response before it posts, or let auto mode post it, holding anything its sensitive-content check flags for you to review. Anything Claude posts is visible to everyone in the channel, and scheduled routines keep using the connectors an admin attached to the channel.

Earlier updates

Sep 23, 2026
Sep 22, 2026
Sep 18, 2026
Sep 17, 2026
All updates