Dec 7, 2026

Claude Tag now supports read-only GitHub access

Admins on Team and Enterprise plans can now let people in Slack ask Claude about a GitHub repository without letting Claude change it.

Surface
Slack
Department
IT and admins
Account type
EnterpriseTeam
Related links
Share

Admins can now give Claude Tag read-only access to a GitHub repository. To set it up, choose Read-only for the repository in Organization settings > Claude Tag > Claude's access. People in a support or sales channel, for example, can ask Claude how the code works, but Claude can't push changes or open pull requests unless another grant allows it.

Available on Team and Enterprise plans. See the docs for more details.

Earlier updates

Dec 4, 2026
Dec 3, 2026
Dec 2, 2026
Dec 1, 2026
All updates