BetaAug 13, 2026

Claude Tag now replies with the channel's context in mind

Claude Tag now reads the whole channel before it decides whether to jump in.

Surface
Slack
Account type
TeamEnterprise
Related links
Share
Claude Tag reads the whole channel before it decides to jump in

Claude Tag reads the room before it jumps in. Claude used to judge each Slack message on its own, and it now uses context from across the entire channel, its memory, and your standing instructions. It's about 30% better at knowing when to respond and when to stay quiet.

The extra context doesn't currently count toward usage or spend limits on any plan.

Earlier updates

Aug 13, 2026
Aug 12, 2026
Aug 11, 2026
Aug 10, 2026
Aug 7, 2026
Aug 6, 2026
All updates