BetaOct 14, 2026

Claude Tag is now supported in Slack Connect channels

Admins can let Claude answer in channels shared with another organization. It is off by default.

Surface
Slack
Department
IT and admins
Account type
TeamEnterprise
Share
Claude Tag settings for #vendors, a Slack Connect channel, guest menu on Channel only

An Owner or Claude Tag admin can now let Claude answer in Slack Connect channels, the ones you share with another organization. It is off by default. Access bundles attached to a channel keep applying once it becomes a Slack Connect channel.

Two more changes arrive in the same release:

  • When a connector action needs your approval, Claude now asks with a private Allow once / Deny card in the thread instead of refusing. Others only see that it is waiting on you.
  • Claude reads Slack's transcript of a voice clip when Slack has one.

Earlier updates

Oct 14, 2026
Oct 9, 2026
Oct 8, 2026
Oct 7, 2026
All updates