BetaDec 17, 2026

Claude can now translate conversations out loud

With live translation, now in beta, you and someone who speaks another language can share one phone, and Claude translates out loud for both of you.

Product
Claude
Feature
Voice
Account type
Individual
Related links
Share

Claude can now translate out loud between you and someone who speaks another language. Live translation is in beta on iPhone and Android, for Pro, Max, and Ultra plans, in all 50 voice mode languages.

To use live translation, update the Claude app on your phone, start a chat, and ask Claude something like “Help me talk with someone who speaks French.” Let the other person know Claude is translating, and double-check anything important, since it can make mistakes.

Earlier updates

Dec 17, 2026
Dec 16, 2026
All updates