Dec 2, 2026

Claude via AWS AI Factories is now available

Enterprises in approved geographies can now run Claude in their own data center, so inputs and outputs stay on premises.

Department
Engineering
Account type
API
Related links
Share
Diagram of Claude inference running in an AWS AI Factory inside your own data center

Enterprises can now run Claude in their own data center, on a dedicated deployment that AWS builds and operates. You provide the data center space, power, and cooling.

Claude is served through Amazon Bedrock inside the AWS AI Factory, with inference running entirely on AI infrastructure in the customer's own data center, so inputs and outputs stay on premises.

Claude via AWS AI Factories is available in approved geographies. To ask about running Claude in your own data center, contact your Anthropic account team.

Earlier updates

Dec 1, 2026
Nov 30, 2026
Nov 24, 2026
All updates