BetaNov 10, 2026

Claude Whiteboards is now available in beta

Brainstorm with your team and Claude on one shared board, then turn it into a doc or a deck, or take it into another tool.

Product
Claude
Feature
Artifacts
Share
Two sticky notes on a shared whiteboard, one by Theo and one by Claude, with reaction stickers

Claude Whiteboards is now available in beta, so you can brainstorm with your team and Claude on one shared board. Talk through a messy plan out loud, and Claude can lay it out as a timeline with owners and dates.

In a retro, everyone adds their notes, and Claude can group them by theme and draft each person's action items. To ask about one part, drag a box around it.

When you're done, Claude can turn the board into a doc or a deck, or you can take it into Lucid, Miro, or Vani by Zoho and carry on there.

It's on all paid plans, on web, desktop, and mobile. It's on by default on Team plans and off on Enterprise plans until an admin turns it on in Organization settings > Artifacts.

Earlier updates

Nov 9, 2026
Nov 6, 2026
Nov 5, 2026
All updates