Claude Whiteboards is now generally available

Claude Whiteboards, where your team brainstorms with Claude on a shared board, is now generally available.

Product
Claude
Feature
Artifacts
Related links
Share

Claude Whiteboards is now generally available and out of the beta it entered in November. Your team brainstorms with Claude on one shared board, where Claude can map out a plan, group everyone's notes by theme, or turn the board into a doc or deck.

Claude Whiteboards is rolling out to Free, Pro, Max, Ultra, Team, and Enterprise plans. On the Free plan, boards can’t be shared by link or invite. It's on by default on Team plans. On Enterprise plans, it turns on by default on January 6 for eligible organizations that haven't chosen a setting. See the Help Center to get started.

Earlier updates

Dec 17, 2026

Dictate with quick write

Quick write, now rolling out in beta, lets you dictate with Claude in other apps on macOS, Windows, and Linux (X11), and what you say is typed where your cursor is.

A dictation bar listening below an email draft, with typed words ending at a blue text cursor
Dec 16, 2026
All updates