Nov 23, 2026

Code Mode is now available on cloud providers

You can now try Code Mode, an experimental feature, in Claude Code terminal sessions on Amazon Bedrock, Google Cloud's Agent Platform, Microsoft Foundry, and Claude Platform on AWS.

Department
Engineering
Related links
Share
Terminal launching Claude Code with Code Mode on Bedrock, above a short Code Mode script

If you use Claude Code through Amazon Bedrock, Google Cloud's Agent Platform, Microsoft Foundry, or Claude Platform on AWS, you can now turn on Code Mode in terminal sessions. Claude combines related tool calls into one piece of JavaScript, which suits jobs that need many of them, like an edit repeated across files.

To start, update to version 2.1.331 or later, check the requirements, and launch Claude Code with Code Mode on:

CLAUDE_CODE_EXPERIMENTAL_CODE_MODE=1 claude

Code Mode is experimental and stays off until you turn it on.

Earlier updates

Nov 20, 2026
Nov 19, 2026
Nov 18, 2026
All updates