Nov 30, 2026

Local code reviews in Claude Code now follow REVIEW.md

Local code reviews in Claude Code now follow the review instructions your team keeps in the root REVIEW.md on your repository's default branch.

Department
Engineering
Related links
Share
Claude Code /code-review command beside a REVIEW.md file that caps Nits per review

Local code reviews in Claude Code now follow the severity guidance, skipped paths, and extra checks your team wrote in the root REVIEW.md on your repository's default branch, so they check for what your team cares about. To start, run /code-review in Claude Code.

The command works on any plan that includes Claude Code. You'll need Claude Code 2.1.333 or later.

Earlier updates

Nov 30, 2026
Nov 24, 2026
All updates