Code Review is now generally available

Code Review leaves research preview for Team and Enterprise, with reviews about 3x faster and a level per repository.

Department
Engineering
Account type
TeamEnterprise
Share
Code Review settings for one repository, with the Review level menu open

Code Review has left research preview. It's now available to Claude Team and Enterprise organizations.

  • Faster: most reviews now finish in 6 to 10 minutes, down from about 20 in research preview.
  • Better findings: Code Review finds more of the bugs that matter, with clear, concise findings that state the problem, what triggers it, and the fix in a few sentences.
  • Tunable: admins choose Quick, Standard (the default), or Deep for each repository.

To start, an admin enables Code Review in Claude Code settings, installs the GitHub App, and selects repositories. Code Review credits of at least $10,000 are on offer to eligible Claude Enterprise organizations that claim them by January 15, 2027. Credits expire 30 days after you claim them. Terms apply.

Earlier updates

Oct 15, 2026
Oct 14, 2026
Oct 9, 2026
Oct 8, 2026
All updates