Code Review now has three review levels

Owners can now choose how thorough Code Review is: Quick, Standard, or Deep.

Department
Engineering
Account type
TeamEnterprise
Share
Code review admin settings with the Review level menu open: Quick, Standard (default), Deep

Owners can now choose how thorough Code Review is: Quick for a lighter pass that's the fastest and costs the least, Standard for a balance of depth, speed, and cost, or Deep for the most thorough pass, which takes the longest and costs the most.

Standard is the default, and you choose a level for each repository in Code Review admin settings.

Earlier updates

Oct 14, 2026
Oct 9, 2026
Oct 8, 2026
All updates