Sep 2, 2026

Build shopping and merchant agents from a working blueprint

A blueprint for two kinds of agent: a shopping agent that acts for the customer and a merchant agent that acts for the store.

Department
Engineering
Account type
API
Share
Build commerce agents with Claude

You can now build shopping and merchant agents from a working reference instead of from nothing. The blueprint covers a shopping agent that acts for the customer and a merchant agent that acts for the store, includes a Claude Code plugin, and runs on the Claude API, Amazon Bedrock, Google Cloud, and Microsoft Foundry.

Retailers running shopping agents on Claude have seen carts up to 35% larger and shoppers 60% more likely to complete a purchase. A companion guide walks through the architecture, latency, and cost techniques, and how to evaluate an agent.

Earlier updates

Sep 1, 2026
Aug 28, 2026
Aug 27, 2026
Aug 26, 2026
All updates