BetaSep 14, 2026

Your app can now decide when a conversation gets summarized

Send the top-level compaction parameter and the API returns a signed compaction block that summarizes the messages you sent.

Department
Engineering
Account type
API
Related links
Share

Your application can now decide when a conversation gets summarized, instead of waiting until it hits a limit. Send the top-level compaction parameter and the API returns a signed compaction block that summarizes the messages you sent. On later requests, send that block first, in place of those messages.

The request can run in the background, and you can keep recent turns word for word after the summary. On-demand compaction is in beta on select models on the Claude API, with the compact-2026-09-04 header.

Earlier updates

Sep 14, 2026
Sep 11, 2026
Sep 10, 2026
Sep 9, 2026
Sep 8, 2026
Sep 4, 2026
All updates