Over 100 Claude Compliance API integrations

IT and security teams on Claude Enterprise and the Claude Platform can now send Claude data to over 100 security and compliance tools.

Account type
EnterpriseAPI
Related links
Share

You can now send Claude data to over 100 security and compliance tools you already use. The tools cover data loss prevention (DLP), SASE, data security, SIEM and security operations, identity, eDiscovery, AI security posture management, and AI observability and telemetry.

On Claude Enterprise, once your organization's Primary Owner turns on the Claude Compliance API and you connect a tool, Claude can make conversation content and activity events available to that tool. The Claude Platform makes only activity events available.

Earlier updates

Sep 28, 2026
Sep 25, 2026
Sep 24, 2026
Sep 23, 2026
All updates