BetaSep 18, 2026

Compliance teams can now get transcripts of Claude in Chrome sessions

The Compliance API's local session endpoints now also return transcripts of Claude in Chrome sessions, in beta for Claude Enterprise organizations.

Product
Claude
Department
SecurityLegal
Account type
Enterprise
Share

Work people do with Claude in the browser can now be part of the same compliance review as Cowork and Claude Code.

The Compliance API's local session endpoints return transcripts of Claude in Chrome sessions, in beta for Claude Enterprise organizations. Use your existing Compliance Access Key with the read:compliance_user_data scope.

Earlier updates

Sep 17, 2026
Sep 16, 2026
Sep 15, 2026
All updates