BetaNov 3, 2026

The Compliance API returns Claude Tag sessions

Transcripts of Claude Tag sessions started in Slack, with the key and scope you already use. In beta.

Surface
Slack
Department
SecurityLegal
Account type
Enterprise
Share

What people hand to Claude in Slack can be part of the same compliance review as their chats and Cowork sessions. The Compliance API's remote session endpoints return transcripts of Claude Tag sessions started in Slack, in beta for Claude Enterprise organizations, including sessions on a self-hosted runner pool.

Use your existing Compliance Access Key with the read:compliance_user_data scope, with nothing else to turn on.

Sessions started by a mention belong to Claude's agent rather than a person, so a list filtered by user_ids[] leaves them out.

Earlier updates

Nov 3, 2026

Plugins auto-connect at Claude login

In beta, plugins an admin sets up now connect automatically on eligible plans when members with a matching email log in to Claude, if the plugin's MCP server accepts Claude as a trusted issuer, with no sign-in page or re-authorizing.

Nov 2, 2026
Oct 30, 2026
All updates