BetaAug 3, 2026

Compliance teams can now get transcripts of Cowork sessions started on web or mobile

Claude Enterprise organizations can retrieve transcripts of Cowork sessions started on web or mobile. In beta.

Product
Claude
Surface
WebMobile
Department
SecurityLegal
Account type
Enterprise
Share

Cowork sessions that start on claude.ai web or mobile are now available through the Compliance API, so you can include them in your audit process. Claude Enterprise organizations can retrieve the transcripts, in beta.

GET /v1/compliance/apps/sessions/remote lists sessions, and GET /v1/compliance/apps/sessions/remote/{session_id}/messages returns one transcript. The Compliance Access Key you already have works, with the read:compliance_user_data scope.

Earlier updates

Jul 28, 2026
Jul 24, 2026
Jul 23, 2026
Jul 22, 2026
All updates