BetaAug 11, 2026

Compliance teams can now get transcripts of sessions on people's own machines

The Compliance API now returns transcripts of Cowork and Claude Code sessions that run on your users' machines. In beta.

Surface
Desktop
Department
SecurityLegal
Account type
EnterpriseAPI
Share

Cowork and Claude Code sessions on users' machines can now be part of your audit process, with some exceptions. The Compliance API returns transcripts of those sessions, in beta for Enterprise organizations.

List sessions across the organization, fetch one session's metadata, or pull its transcript, with your existing Compliance Access Key.

Separately, Claude API responses carry an anthropic-workspace-id header naming the workspace the request resolved to.

Earlier updates

Aug 10, 2026
Aug 7, 2026
Aug 6, 2026
Aug 5, 2026
All updates