Compliance API transcripts of Microsoft 365 sessions are now generally available

The Compliance API's local session endpoints are now generally available for Claude for Microsoft 365 sessions in Excel, PowerPoint, Word, and Outlook.

Product
Claude
Department
SecurityLegal
Account type
Enterprise
Share

The Compliance API's local session endpoints are now generally available for Claude for Microsoft 365 sessions in Excel, PowerPoint, Word, and Outlook, so you can build retention and review on them alongside Cowork and Claude Code.

To look up a name from the ID on an activity, use a Compliance Access Key with the read:compliance_user_data scope.

Earlier updates

Sep 24, 2026
Sep 23, 2026
Sep 22, 2026
Sep 18, 2026
All updates