Introducing integrations with 28 security and compliance tools

New Compliance API integrations let IT and security teams govern Claude like the rest of their stack.

Product
Claude
Account type
EnterpriseAPI
Related links
Share

We're introducing 28 integrations, some in preview or coming soon, that connect Claude to the security and compliance tools your team already runs, in categories such as DLP, SIEM, identity, and eDiscovery.

All of them are built on the Claude Compliance API, which gives you programmatic access to two kinds of data: conversation content from Claude Enterprise (chats, uploaded files, and projects), and activity events across Claude Enterprise and the Claude Platform (logins, admin actions, and configuration changes).

Earlier updates

May 19, 2026
May 13, 2026
May 12, 2026
May 11, 2026
All updates