Compliance API is now self-serve

Admins of eligible standalone Claude API and Claude Platform on AWS organizations can now turn on the Compliance API in Claude Console.

Account type
API
Share
Claude Console Compliance page with the Compliance API switch turned on by an admin

If you're an admin of an eligible standalone Claude API or Claude Platform on AWS organization, you can now turn on the Compliance API yourself in Claude Console, with no request to your Anthropic account team. It's generally available. Turning it on takes effect right away and also turns on audit logging.

To start, turn on the Compliance API on the Compliance page, then, on the Claude API, create a new Admin API key. Only keys created after the Compliance API is on can read the Activity Feed. Reading chats, files, and projects needs a Claude Enterprise organization.

Earlier updates

Aug 5, 2026
Aug 3, 2026
Jul 28, 2026
Jul 24, 2026
All updates