BetaDec 9, 2026

Compliance API now shows Microsoft Purview sensitivity labels in beta

In beta, eligible Claude Enterprise organizations can now get the Microsoft Purview sensitivity labels of uploaded files through the Compliance API.

Product
Claude
Account type
Enterprise
Share
Compliance API JSON with the purview_sensitivity_labels field highlighted, holding a label ID

The Compliance API now shows the Microsoft Purview sensitivity labels of Word, Excel, PowerPoint, and PDF files that members upload to a chat or project. There's nothing to turn on, and because labels come from each uploaded file itself, there's nothing to set up in Purview.

For example, when someone adds a spreadsheet labeled Confidential to a project, the upload event for that spreadsheet in the Activity Feed can include that label's ID. The file metadata and chat messages endpoints can also return labels for files in chats.

Earlier updates

Dec 9, 2026
Dec 8, 2026
All updates