Compliance API session transcripts are now out of beta

The Compliance API session endpoints are now generally available for Cowork and Claude Code sessions.

Department
SecurityLegal
Account type
Enterprise
Related links
Share

The Compliance API session endpoints are now generally available for Cowork and Claude Code sessions, so audit and governance teams can build on them as a stable part of their process.

The local session endpoints also return transcripts of Claude Science sessions and Claude for Microsoft 365 sessions in Excel, PowerPoint, Word, and Outlook, in beta for Enterprise organizations. Use your existing Compliance Access Key and the read:compliance_user_data scope.

Earlier updates

Aug 26, 2026
Aug 25, 2026
Aug 24, 2026
Aug 21, 2026
Aug 20, 2026
All updates