BetaSep 2, 2026

Background mode for computer use

In beta on Pro and Max plans, Claude can now use apps on your Mac in the background in Claude Cowork and Claude Code.

Surface
Desktop
Account type
Individual
Share
Claude Desktop computer use settings with Background chosen over Full control

Claude can now use apps on your Mac in the background in Claude Cowork and Claude Code, clicking, typing, and opening apps while you keep working in another window.

Before, computer use took over your screen, mouse, and keyboard, and that mode is now called Full control mode. Background mode is for tasks that don't have a connector, like an internal dashboard or a legacy portal.

Background mode is in beta on Pro and Max plans, in the Claude Desktop app on macOS. If you already use computer use on macOS 15 or later, you've been moved to Background mode. Otherwise, turn it on in Settings > General > Computer use.

Earlier updates

Sep 2, 2026
Sep 1, 2026
Aug 28, 2026
Aug 27, 2026
All updates