BetaNov 20, 2026

Computer use in beta for Team and Enterprise

Computer use is rolling out gradually in beta to Team and Enterprise plans, and it stays off until an Owner or Primary Owner turns it on for the organization.

Product
Claude
Surface
Desktop
Department
IT and admins
Account type
TeamEnterprise
Related links
Share

Team and Enterprise organizations can now turn on computer use, so Claude takes screenshots and works in the apps each member approves in Claude Desktop on Mac or Windows. Computer use is in beta and rolling out gradually.

On these plans, computer use works in the new Claude experience, where Chat and Cowork unified is turned on, not in Claude Code or in tasks started with the separate "Cowork" option.

There's no sandbox between Claude and a member's apps, and what's on screen could lead Claude to take unintended actions. Through approved apps, Claude can open, change, or delete files outside connected folders, and folder limits and Read only don't apply.

Computer use is off by default, and Owners and Primary Owners can turn it on or off, or change the App access lists that block or allow apps. The lists have gaps. Turning computer use off or changing the lists can take about an hour or longer, and until then Claude keeps the access it had.

Computer use isn't available to some organizations, including those with the HIPAA-ready configuration, Zero Data Retention for Claude Code, customer-managed encryption keys, or FERPA or K-12 settings.

Update, December 10: Computer use now also works in Claude Code, in the Code tab of Claude Desktop on Mac and Windows and in the terminal on Mac. See the Help Center for more details.

Earlier updates

Nov 20, 2026
Nov 19, 2026
Nov 18, 2026
Nov 17, 2026
All updates