Computer use tool is now generally available

The computer use tool is now out of beta, with a new toolset version.

Department
Engineering
Account type
API
Share

The computer use tool is now out of beta as computer_toolset_20260801. Batch actions let a click, a type, and a screenshot come back as one turn, so your agent makes fewer round trips for the same work. Zoom is on by default, and you can configure each member through configs.

Earlier beta versions remain available for existing integrations, but upgrading changes the request shape and tool handling. The new toolset is supported with Claude Fable 5, Claude Mythos 5, Claude Opus 5, Claude Sonnet 5, and Claude Opus 4.8 on the Claude API.

Earlier updates

Aug 18, 2026
Aug 13, 2026
Aug 12, 2026
Aug 11, 2026
Aug 10, 2026
Aug 7, 2026
All updates