BetaDec 4, 2026

Computer use in Claude Code is now in beta on Team and Enterprise

In Claude Code, you can now direct Claude to click and type in desktop apps you approve, in a beta rolling out on Team and Enterprise plans.

Surface
DesktopCLI
Department
IT and admins
Account type
TeamEnterprise
Related links
Share

On Team and Enterprise plans, you can now direct Claude to click and type in desktop apps you approve with computer use in Claude Code. It works from the Code tab in Claude Desktop on Mac and Windows, or from the terminal on Mac.

Computer use is in beta and rolling out gradually to eligible Team and Enterprise organizations, and it's off by default. Your organization's Owners and Primary Owners turn it on in Organization settings > Capabilities. If computer use is already on for your organization, you don't need to turn on anything else for Claude Code.

Earlier updates

Dec 4, 2026
Dec 3, 2026
Dec 2, 2026
All updates