To start, open Gmail, Google Calendar, or Google Drive in Customize and choose Add another account. Multiple accounts work on claude.ai, the desktop app, and the iOS and Android apps.
Multiple accounts are in beta on Free, Pro, and Max plans.
You can now connect more than one Gmail, Google Calendar, or Google Drive account, so you can search all your inboxes or find a time that works across your calendars in a single chat.
To start, open Gmail, Google Calendar, or Google Drive in Customize and choose Add another account. Multiple accounts work on claude.ai, the desktop app, and the iOS and Android apps.
Multiple accounts are in beta on Free, Pro, and Max plans.
The Rust SDK for the Claude API is now available in public beta, so you can build with Claude in Rust using typed requests and responses.
Claude for PowerPoint now builds several slides at once, so you can get a full deck back sooner.
Claude Enterprise admins can now review the security controls for Claude in Excel, Word, PowerPoint, and Outlook in the security center.
Connect Claude to MCP servers inside your private network with MCP tunnels, now generally available on Claude Enterprise.
Claude for Word now lists its edits to a counterparty's markup as tracked changes in one place, so you can accept or reject each one.
In Claude Desktop on third-party (3P), you can now send files to the HTTP servers among your managed Model Context Protocol (MCP) servers and save the files they return.
Design and Slides, for making designs and slide decks with Claude, are now generally available in Claude Desktop on third-party (3P).
You can now have a voice conversation with Claude in Claude Code on web and desktop, in beta on Pro, Max, Ultra, and Team plans.
