BetaJun 8, 2026

See how your connector performs across Claude

Published connectors get a dashboard for adoption, errors, and latency, and you can submit to the directory in-app.

Product
Claude
Feature
Plugins
Department
Engineering
Account type
TeamEnterprise
Share
Connector Metrics panel: active users, error rate, and latency by Claude product

If you publish a connector in the directory, you now get a dashboard that shows how it performs across Claude products:

  • Adoption: active users, total tool calls, and directory rank over time.
  • Health: a health score, error rates, and latency, with per-tool error breakdowns.
  • Usage by product: tool calls in Claude, Claude Code, Cowork, and more.

You can also submit connectors to the directory from inside Claude. The dashboard is in public beta, on the Submissions page. You need Admin or Owner access on a Team or Enterprise plan, and Enterprise Owners can delegate access with a custom role.

Earlier updates

Jun 2, 2026
Jun 1, 2026
May 29, 2026
May 28, 2026
All updates