Claude Console gets new navigation

The Claude Console sidebar now groups pages into sections, with search, docs, and your credit balance in a new top bar.

Department
Engineering
Account type
API
Share
New Claude Console sidebar with the Messages panel open and Playground selected

Claude Console pages are now grouped into sidebar sections, such as Messages and Agents, instead of one long scrolling list. Each section opens its own short menu, and some sections have a new overview page. A few pages are renamed or merged.

The new navigation is on for every Claude Console organization, self-serve and sales-managed, with nothing to turn on. Open the Claude Console to see it.

Earlier updates

Nov 17, 2026
Nov 16, 2026
Nov 13, 2026
Nov 12, 2026
All updates