You can now create personal and service account keys in the Console

You can now create personal keys and service account keys in the Claude Console.

Account type
API
Share
Claude Console API keys page with a service account key and a personal key

You can now create personal keys and service account keys in the Claude Console. They act as you or as a service account, with the same permissions, and stop working when you leave the organization or the service account is archived, so admins can track usage per account.

Keys can be scoped to one workspace or work on admin endpoints and across every workspace the account can reach. Workspace API keys remain supported as a legacy option.

Earlier updates

Aug 27, 2026
Aug 26, 2026
Aug 25, 2026
All updates