Control mobile app access for your organization

Owners on Team and Enterprise plans can restrict or block access to their organization from the Claude mobile apps.

Product
Claude
Surface
Mobile
Department
IT and admins
Related links
Share
Organization settings with the Mobile app restriction menu set to Block unmanaged apps

Owners on Team and Enterprise plans can now control whether members reach their organization from the Claude mobile apps. There are three options: No restriction, Block unmanaged apps, which allows only Claude for Intune (iOS, on Enterprise plans that have set it up), and Block all mobile apps. On Enterprise, you can also set it for each custom role.

Organizations start at No restriction, except those that enable HIPAA for the first time starting December 2, which start at Block all mobile apps. The setting doesn't affect Claude on the web, including in a phone's browser, or Claude Desktop, and push notifications may still arrive.

Earlier updates

Dec 2, 2026
Dec 1, 2026
Nov 30, 2026
All updates