Claude Cowork and chat are now one Claude

Everything Cowork does is rolling out to any conversation, starting on Pro, Max, and Ultra plans.

Product
Claude
Account type
Individual
Related links
Share
Claude sidebar tooltip reads Chat and Cowork unified beside a chat where Claude made a slide deck

Everything Cowork does is now available from any conversation. Ask a quick question or hand Claude a bigger task, like a report, a spreadsheet, or a presentation, without choosing a mode first. Your chats, Cowork tasks, projects, connectors, and skills carry over, and there's nothing to turn on.

Rolling out to Pro, Max, and Ultra plans on web, desktop, and mobile over the following weeks. Team and Free plans follow, and Enterprise admins hear from us at least 30 days before anything changes for their organization.

Earlier updates

Sep 16, 2026
Sep 15, 2026
Sep 14, 2026
Sep 11, 2026
Sep 10, 2026
All updates