Claude Cowork now makes standard artifacts

Artifacts you make in Claude Cowork now work like any other artifact in Claude, and they're generally available.

Product
Claude
Feature
Artifacts
Share
Cowork sidebar beside a turn that made a standard artifact, Return label request

Claude Cowork now makes the same artifacts you get elsewhere in Claude, the kind that launched first in Claude Code.

Live artifacts made before August 19 stay in the Artifacts view and keep working. Organizations with customer-managed encryption keys, zero data retention, or a HIPAA-ready configuration keep using live artifacts.

Earlier updates

Aug 19, 2026
Aug 18, 2026
Aug 13, 2026
All updates