Claude gets its own browser in Cowork

Cowork now has a built-in browser, so Claude can check pages and fill forms without borrowing your Chrome browser.

Product
Claude
Surface
Desktop
Related links
Share

Cowork now has its own browser, so Claude can handle the web part of a task without borrowing your Chrome browser.

When a task needs a website, a browser opens in the side panel and Claude navigates, reads, clicks, and types, whether that's filling in a form or pulling numbers from a dashboard. Your sign-ins are shared across Cowork sessions, so you log in once.

The browser is in the desktop app, rolling out to Pro, Max, Ultra, and Team, and Enterprise admins turn it on for their organization. Pick which browser Claude uses under Settings > Cowork in the desktop app.

Earlier updates

Aug 26, 2026
Aug 25, 2026
Aug 24, 2026
Aug 21, 2026
Aug 20, 2026
All updates