BetaNov 2, 2026

Claude Cowork now supports EDR sensors

In beta, admins can now run their EDR sensor inside the virtual machine where Claude Cowork runs code on the user's computer.

Product
Claude
Surface
Desktop
Account type
TeamEnterpriseAPI
Related links
Share

You can now run your endpoint detection and response (EDR) sensor inside the virtual machine where Claude Cowork runs code, which the computer's own sensor can't see into. The EDR sensor reports the activity it detects to the tools your security team already uses, but the sensor doesn't block that activity.

The beta covers local Cowork sessions in Claude Desktop on macOS and Windows, on Team and Enterprise plans and through Amazon Bedrock, Google Cloud, or Microsoft Foundry. Nothing is installed until IT deploys a supported vendor's sensor through MDM.

Earlier updates

Nov 2, 2026
Oct 30, 2026
Oct 29, 2026
All updates