BetaJul 7, 2026

Claude Cowork is now available on web and mobile

Cowork sessions now run remotely, in beta, so work continues when you close your laptop. Max plans come first.

Product
Claude
Surface
WebMobile
Account type
Individual
Share
Claude.ai in a browser set to Cowork, beside a phone showing the Cowork task list

Claude Cowork now runs on web and mobile, not only on desktop. Sessions run remotely, in beta, and they and their files are saved to your Claude account, so you can pick them up on any device.

Close your laptop and the work carries on. Scheduled tasks run even when none of your devices is online.

Chat and Cowork now share a home too: your projects and artifacts from both are in one place.

We're rolling this out over several weeks. The Max plan comes first, and more plans follow.

Earlier updates

Jul 2, 2026
Jul 1, 2026
Jun 30, 2026
Jun 29, 2026
Jun 26, 2026
All updates