New connectors for Blender, Adobe, Ableton, and other creative tools

Claude now works alongside Ableton, Adobe, Affinity, Autodesk Fusion, Blender, Resolume, SketchUp, and Splice.

Product
Claude
Feature
Plugins
Department
Design
Share
Claude's connector directory with Blender connected and Adobe ready to add

You can now connect Claude to the software you already make things in. The new connectors cover Ableton, Adobe for creativity, Affinity by Canva, Autodesk Fusion, Blender, Resolume Arena and Wire, SketchUp, and Splice.

What each one does depends on the tool:

  • Blender: a natural-language way into its Python API and documentation, built by the Blender developers.
  • Adobe for creativity: more than 50 tools across Creative Cloud apps, including Photoshop, Premiere, and Express.
  • Autodesk Fusion: create and modify 3D models in conversation, with a Fusion subscription.
  • Splice: search its catalog of royalty-free samples without leaving Claude.

Earlier updates

Apr 23, 2026