Grant admin permissions without making someone an Owner

Custom roles on Enterprise plans can now give members access to specific admin areas, like billing or privacy.

Product
Claude
Department
IT and admins
Account type
Enterprise
Share
A custom role's Admin permissions tab with Billing set to Can view and Analytics to No access

You can now give someone access to billing or privacy without making them an Owner.

Custom roles on Enterprise plans include admin permissions for specific administrative areas, so fewer people need the keys to everything, and work doesn't have to wait on the few who hold them. Edit roles in Organization settings > Roles.

Earlier updates

Jun 1, 2026
May 29, 2026
May 28, 2026
All updates