Control connector access with custom roles

Enterprise admins can decide which connectors, and which tools on each connector, every custom role can use.

Product
Claude
Department
IT and admins
Account type
Enterprise
Share
A custom role's Connectors tab with Asana tools set to allowed or blocked

You can now roll out a connector to the team that needs it, and limit it to the tools you're comfortable with.

Custom roles on Enterprise plans cover connectors: for each role, you choose which connectors are available and which individual tools on them its members can use, in Organization settings > Roles.

Earlier updates

May 28, 2026
May 27, 2026
May 21, 2026
May 19, 2026
May 13, 2026
All updates