BetaOct 20, 2026

Give a custom role an Owner's admin permissions

Owner access gives full admin permissions while the role still governs models, connectors, and features. In beta.

Product
Claude
Department
IT and admins
Account type
Enterprise
Share
A custom role's Admin permissions tab with Owner access set to Can manage

You can now give someone an Owner's admin permissions and still govern which models, connectors, and features they use. Owners skip custom roles, so until now it was one or the other.

Turn on Owner access on a role's Permissions tab in Organization settings > Roles, and people in its groups get full admin access under the rest of that role's limits.

Owner access is in beta on Claude Enterprise and doesn't cover what only the Primary Owner can do. It applies to members whose role is set to Custom, so add an Owner to the group before you change their role.

Anyone who manages Identity & Access can turn on Owner access, for their own role too, so keep that permission to people you trust with it.

Earlier updates

Oct 19, 2026
Oct 15, 2026
Oct 14, 2026
All updates