Customer-managed encryption keys for Claude Enterprise

Eligible Claude Enterprise organizations can now encrypt certain new Claude data at rest with a key they hold in their own cloud account.

Account type
Enterprise
Related links
Share
Data and privacy settings: an AWS encryption key, Marchfell primary key, marked Connected

Eligible Claude Enterprise organizations can now encrypt certain new Claude data at rest, such as chats, projects, and files, with a key in their own cloud account, instead of a key Anthropic manages. You can revoke the key, and the CMEK docs explain what that covers.

Customer-managed encryption keys (CMEK) are generally available on claude.ai and in Claude Code in the terminal. Ask your Anthropic account team for access. Once Anthropic enables CMEK, your Owner or Primary Owner connects a key. Only content stored after that is encrypted with the key.

Earlier updates

Jun 15, 2026
Jun 12, 2026
Jun 11, 2026
Jun 9, 2026
Jun 8, 2026
All updates