Customer-managed encryption keys are now available on the Claude Platform

Customer-managed encryption keys (CMEK) are now generally available, so eligible Claude Platform organizations can encrypt certain stored data with a key they control.

Account type
API
Related links
Share
Claude Console Data retention page listing a customer-managed AWS encryption key

Organizations on the Claude Platform can now encrypt certain data at rest with a key they own in their cloud key management service (KMS), either AWS KMS or Google Cloud KMS.

You rotate and revoke the key in your KMS, and your KMS can log key operations. The CMEK docs explain what revoking a key covers.

CMEK covers the Claude API and the Claude Console. Ask your Anthropic account team for access, then an admin attaches a key to each workspace in the Claude Console or with the Admin API. Workspaces without a key aren't affected.

Earlier updates

May 29, 2026
May 28, 2026
May 27, 2026
All updates