Dec 8, 2026

Updates to our Usage Policy and cyber safeguards for cryptanalysis

We're expanding our cyber safeguards and updating our Usage Policy to prevent new or improved ways to break widely used cryptography.

Feature
Safeguards
Share

We have expanded our cyber safeguards and are updating our Usage Policy to address the accelerating mathematical capabilities of advanced models. Both changes focus on preventing the advancement of methods to break widely used cryptography deployed in real-world systems.

Starting today, our Usage Policy will prohibit using Claude to develop novel or improved methods to break widely used cryptography, or to solve the mathematical problems its security relies on.

The expanded safeguards are live on Claude Opus 5.5, Fable 5.2, and Mythos 5.2, and are expected to affect less than 0.006% of sessions on Opus.

These new safeguards cover research aimed at finding new ways to break widely used cryptography, such as attacks on today's standard algorithms, their post-quantum replacements, or the design of secure communication protocols. User requests impacted by these safeguards will soon show under a "cryptanalysis" category, and the safeguards apply to all customers, including those in the Cyber Verification Program.

The changes aren't intended to restrict adding encryption to an app, developing non-cryptographic quantum algorithms, or finding bugs in cryptography code. Customers should still be able to fix flaws such as outdated cipher suites or weak random seeds, and update code to follow current best practices. The safeguards may block some non-violative work, including the design of new cryptography and math research that overlaps with it, like number theory and computational complexity theory. They may also flag permitted work by mistake, and we'll keep refining our safeguards to reduce these false positives. To report one, use /feedback in Claude Code.

Earlier updates

Dec 8, 2026
Dec 7, 2026
Dec 4, 2026
All updates