Cyber Verification Program now takes constrained product applications

The Cyber Verification Program (CVP) is accepting constrained product applications for Defense Access. Data retention is required.

Feature
Safeguards
Department
Security
Account type
EnterpriseAPI
Related links
Share

Now organizations can apply to offer certain types of cyber products on Claude through the Cyber Verification Program (CVP). Constrained product applications are now available. With a constrained product, customers use something you built for defensive security work but can’t direct the model or see its raw output. CVP is accepting applications for Defense Access, and data retention is required for these types of products. Applications for unconstrained products aren’t available yet.

You can apply in the Verification Portal once your organization is approved for a CVP tier. Each service or product you offer needs its own approval.

Earlier updates

Nov 20, 2026
Nov 19, 2026
Nov 18, 2026
Nov 17, 2026
All updates