Oct 6, 2026

The Cyber Verification Program now has three access tiers

Security teams can apply for Defense, Red Team, or Specialized Access, each with our most capable models.

Feature
Safeguards
Department
Security
Share
Application step asking which level of access you need: Defense, Red Team or Specialized Access

We've expanded the Cyber Verification Program, which gives qualifying security professionals advanced cyber capabilities with fewer blocking classifiers. It now has three access tiers:

  • Defense Access: defensive work such as security operations, incident response, malware reverse-engineering, and vulnerability analysis.
  • Red Team Access: adds authorized penetration testing and red-teaming. This tier is for organizations only.
  • Specialized Access: the fewest cyber blocks, reserved for a limited set of verified organizations. Existing Project Glasswing members move to this tier.

Each tier includes our most capable models, including Claude Opus 5.5, Claude Sonnet 5.5, and Claude Mythos 5.1.

Earlier updates

Oct 6, 2026
Oct 5, 2026
Oct 2, 2026
Oct 1, 2026
Sep 30, 2026
Sep 29, 2026
Sep 28, 2026
All updates