Dec 4, 2026

Enterprise organizations can now delete Claude Tag sessions

Enterprise organizations can now delete Claude Tag sessions automatically after a set period of inactivity, or one at a time through a beta Compliance API endpoint.

Product
Claude Tag
Department
IT and admins
Account type
Enterprise
Related links
Share
Two code cards: a Claude Tag session listed, then a Compliance API DELETE request for it

Enterprise organizations can now delete Claude Tag sessions, along with their transcripts, so they keep only what they need. Set Retention period for Claude Tag sessions in Organization settings > Data and privacy, and the setting can delete sessions that stay inactive longer than that period.

To delete a single session started in Slack, send a DELETE request with its ID to the beta Compliance API endpoint.

Deleting a Claude Tag session stops any work still running in it, you lose any output that isn't saved yet, and you can't restore the session.

Earlier updates

Dec 3, 2026
Dec 2, 2026
All updates