BetaDec 21, 2026

Introducing Claude 3D Builds, now in beta

Describe an object you want to make, and Claude designs a 3D model you can refine, test, and build.

Product
Claude
Account type
Individual
Related links
Share
A 3D editor window showing a winged unicorn toy model on wheels with gears, on a gray background
  • Design it: Start with a description, photo, sketch, or CAD file. Ask Claude for changes, or adjust the model yourself.
  • Try it: See how your design behaves in a simulation, or run a stress test to see an early estimate of where a part might bend or break. It's an estimate, so test anything that holds weight or affects safety in real life too.
  • Build it: Get parts and step-by-step instructions. Export STL or 3MF files for 3D printing, or a STEP file for other CAD software. Claude can also help you build with other materials, including printable templates.

To start, ask Claude to use 3D Builds in a chat. You can also open Your library or Artifacts in the sidebar, select +, and choose 3D Builds.

Claude 3D Builds is available in beta on Pro, Max, and Ultra plans, on the web, in the desktop app, and on iOS and Android. Read our Help Center article to learn more.

Earlier updates

Dec 21, 2026
Dec 19, 2026

Also shipped this week: December 14–18

Developers can now use the keyboard to select text and open links in Claude Code's fullscreen mode and bring back older messages in VS Code, and admins can set up company sign-in for Claude Code through their LLM gateway.

Dec 18, 2026
All updates