Design and Slides are now generally available in Claude Desktop on 3P

Design and Slides, for making designs and slide decks with Claude, are now generally available in Claude Desktop on third-party (3P).

Product
Claude
Feature
Design
Surface
Desktop
Department
IT and admins
Related links
Share
A slide open for editing, its serif heading selected under a formatting bar, on a lavender ground

Design and Slides are now generally available in Claude Desktop on third-party (3P), so your users can ask Claude for a slide deck or a design, like a wireframe, and edit what comes back right in the artifact.

To turn them on for your organization's users, an admin goes to Organization settings > Desktop 3P > Capabilities in the Enterprise Admin Console and turns on Artifacts, then Design, Slides, or both.

You can also give Claude a design system, which is a folder of your brand's colors, type, logos, and rules, so your designs and decks follow your brand. Admins can share a design system with your organization as a plugin, and users can add their own in Settings > Design systems.

Earlier updates

Dec 15, 2026
Dec 14, 2026
All updates