BetaNov 19, 2026

Design and Slides in beta on Claude Desktop with a third-party provider

Organizations that run Claude Desktop version 4.16336.0 or later through a third-party provider can now ask Claude for a design or slide deck and edit it, in beta.

Product
Claude
Feature
Design
Surface
Desktop
Department
Design
Account type
API
Share

You can now ask Claude for a design, such as a wireframe, or a slide deck in Claude Desktop when it runs through a provider you configure, such as Amazon Bedrock, Google Cloud, Microsoft Foundry, or a compatible gateway you operate, and edit the result directly in the artifact.

To start one, open the Artifacts page or type /design or /slides. Claude can also choose either type on its own.

On Claude Desktop version 5.11492.0 or later, Claude can follow a design system you add on your computer or one an admin publishes as a plugin. Designs and decks can't be shared with other users inside Claude, but designs export to HTML, PDF, and PNG, and decks export to PowerPoint, PDF, and HTML.

Design and Slides are off by default, and an admin turns on Artifacts, then Design, Slides, or both, for your organization.

Earlier updates

Nov 18, 2026
Nov 17, 2026
Nov 16, 2026
Nov 13, 2026
All updates