BetaSep 16, 2026

Ask for designs, decks, and docs in any conversation

Ask for a design, a deck, or a document in any conversation, and edit it with Claude or directly.

Share
A chat asks for a holiday window sign; the Claude Design file opens on a canvas beside it

Ask for a design, a deck, or a document in any conversation, or from the Artifacts tab, and edit it with Claude or directly.

Claude Design now works inside your conversations, Claude Slides lets you start a presentation from a slide template instead of a blank page, and Claude Docs lets you write a document with Claude and your team and keep it up to date as it changes.

Artifacts are on every plan, including Free. The Design, Slides, and Docs templates are in beta on paid plans: on by default for Pro, Max, Ultra, and Team, and off on Enterprise until an Owner turns each one on.

Earlier updates

Sep 15, 2026
Sep 14, 2026
Sep 11, 2026
Sep 10, 2026
All updates