Sep 17, 2026

Built-in browser now available in Claude Desktop on third-party (3P)

Admins can now turn on a built-in browser for Cowork and Code sessions in Claude Desktop on third-party (3P).

Product
Claude
Surface
Desktop
Department
IT and admins
Share
Claude Desktop managed-settings.json code card turning on the built-in browser, on peach

With the built-in browser, people can direct Claude to read pages, click, type, and fill in forms on the sites they work in.

To start, set builtinBrowserEnabled to true in your managed configuration and restart Claude Desktop, or turn it on from the Enterprise Admin Console if you manage the app there.

The built-in browser is available in Claude Desktop on third-party (3P), which sends model inference through a provider your organization configures.

The built-in browser is off by default, and once it's on, it adds a Browser pane where people sign in to sites. After a person approves a site, that person can work with Claude on the site's pages as they appear to them, including pages behind their sign-in.

Admins can choose which sites Claude may open.

Earlier updates

Sep 16, 2026
Sep 15, 2026
Sep 14, 2026
Sep 11, 2026
All updates