Dec 16, 2026

You can now send and save files with managed MCP servers

In Claude Desktop on third-party (3P), you can now send files to the HTTP servers among your managed Model Context Protocol (MCP) servers and save the files they return.

Product
Claude
Surface
Desktop
Department
IT and admins
Share
Diagram of Claude Desktop sending one file to a managed MCP server and saving the file it returns

In Claude Desktop on third-party (3P), you can now have Claude send a session's files to the http servers in managedMcpServers and save the files those servers send back, except in SSH and WSL sessions.

Sending files and saving files are each off by default, and mcpFileUploadsEnabled turns on sending while mcpFileDownloadsEnabled turns on saving. Each setting applies to every one of those servers at once, so turning on either setting is only for setups where admins trust each of those servers.

File transfers with managed MCP servers are available in Claude Desktop version 19.28495.1 and later.

Earlier updates

Dec 15, 2026
Dec 14, 2026
All updates