Sep 10, 2026

Auto-delete idle sessions in Claude Desktop on third-party (3P)

Admins of Claude Desktop on third-party (3P) can now choose how many days idle sessions stay on people's devices before they're deleted.

Product
Claude
Surface
Desktop
Department
IT and admins
Share
Claude Desktop managed-settings.json code card with chat, Cowork and Code retention days, on lavender

You can now have idle chat, Cowork, and Code sessions permanently deleted from people's devices automatically, along with the files the app stored for them, after a number of days you choose.

To start, set chatSessionRetentionDays, coworkSessionRetentionDays, or codeSessionRetentionDays to a number of days, one setting per kind of session; sessions are kept for any kind whose setting you leave unset.

Session retention is available now for organizations that run Claude Desktop on third-party (3P), which sends model inference through a provider the organization configures.

See the docs for more details.

Earlier updates

Sep 9, 2026
Sep 8, 2026
Sep 4, 2026
Sep 3, 2026
Sep 2, 2026
All updates