Owners can now set the most-used Claude Desktop settings from Organization settings, with no device management push, and limit which workspace folders people can use with Claude.
Managing Desktop settings is in beta on Claude Enterprise.
Set the most-used Desktop settings with no device management push. In beta.
Owners can now set the most-used Claude Desktop settings from Organization settings, with no device management push, and limit which workspace folders people can use with Claude.
Managing Desktop settings is in beta on Claude Enterprise.
Refuse requests to covered services from addresses not on your list, which limits where a leaked API key can be used. In beta.
A new Admin API endpoint ends a member's sessions and trusted devices without removing them from your organization. In beta.
Centralized management at admin.claude.com runs single sign-on, SCIM, domains, and groups from the parent organization, in beta.
A new page in Organization settings shows each control's current value, the recommended value where there is one, and where to change it. In beta.
Connect your bank and card accounts and ask about your money in your own words. Read-only, on Pro, Max, and Ultra in the US.

There are now over 25 partner agents and products, and eligible enterprise customers can apply committed spend toward them.
Transcripts of Claude Tag sessions started in Slack, with the key and scope you already use. In beta.
In beta, plugins an admin sets up now connect automatically on eligible plans when members with a matching email log in to Claude, if the plugin's MCP server accepts Claude as a trusted issuer, with no sign-in page or re-authorizing.