BetaSep 8, 2026

Enterprise Admin Console now manages Claude Desktop on third-party clouds

Admins of Claude Desktop on third-party clouds can now manage it from the Enterprise Admin Console, an optional web console in beta.

Product
Claude
Surface
Desktop
Department
IT and admins
Account type
API
Related links
Share
Admin settings for Claude Desktop: Bedrock as inference provider, sign-in required

In beta, admins can now manage Claude Desktop on third-party clouds from the Enterprise Admin Console without pushing an MDM profile or running a bootstrap server. There, you set the inference method, MCP servers, plugins, users, and role-based access. The console is optional, and MDM profiles and bootstrap servers still work.

Each person's app gets its settings when they sign in, and model requests keep going to your inference provider on Amazon Bedrock, Google Cloud, or Microsoft Foundry.

The console is for organizations that run Claude Desktop on third-party clouds, once Anthropic sets up an organization for their deployment. To start, ask your Anthropic representative, then sign in at claude.ai/admin-settings.

Earlier updates

Sep 4, 2026
Sep 3, 2026
Sep 2, 2026
Sep 1, 2026
All updates