Claude Desktop's browser now lets you allow a site to reach your local network

The built-in browser has a per-site setting and asks the first time a site tries to reach your computer or network.

Product
Claude
Surface
Desktop
Related links
Share

Claude Desktop's built-in browser now lets you allow a site to reach your local network. The first time an HTTPS site tries to reach an app on your computer or a device on your network, you decide whether to allow it, and the choice stays in a per-site Local network access setting in the browser's menu.

Admins on third-party deployments can block devices with builtinBrowserBlockedDomains, though not local apps.

Earlier updates

Oct 29, 2026
Oct 28, 2026
Oct 27, 2026
All updates