Dec 10, 2026

SharePoint lists and OneNote now in Claude Desktop on third-party (3P)

For organizations that route Claude Desktop through their own inference provider, the built-in Microsoft 365 connector now works with SharePoint lists and HTML pages, OneNote, and sharing links, as its permission settings allow.

Product
Claude
Feature
Plugins
Surface
Desktop
Department
IT and admins
Share

You can now work with SharePoint lists and HTML pages, OneNote, and sharing links through the built-in Microsoft 365 connector, and find a coworker's contact details in people search. These additions are available in Claude Desktop on third-party (3P), which sends model inference through a provider your organization configures.

Your admin chooses which of these you can use through the connector's scope setting, and by default you're asked to confirm before a SharePoint list or page is changed or published.

To turn on OneNote, admins add its new permissions to scope, after every computer in the organization has version 19.9903.0 of the Claude desktop app. See the docs for more details.

Earlier updates

Dec 10, 2026
Dec 9, 2026
All updates