Dec 10, 2026

Memory controls for Claude Desktop on third-party (3P)

If your organization sends Claude Desktop's inference through a provider it configures, admins can now turn off Claude's memory outside Code.

Product
Claude
Surface
Desktop
Department
IT and admins
Share

Admins can now turn off Claude's memory outside Code by adding mcp__memory to disabledBuiltinTools.

If you already have mcp__memory in disabledBuiltinTools to block an MCP server named memory, that entry now turns off Claude's memory outside Code too.

The mcp__memory entry works in version 19.9903.0 and later of Claude Desktop on third-party (3P).

Earlier updates

Dec 10, 2026
Dec 9, 2026
All updates