Dec 10, 2026

Claude Desktop adds new AWS and Google Cloud providers

Organizations that run Claude Desktop on third-party (3P) can now choose Claude Platform on AWS or Claude Models on Google Cloud (Anthropic managed) as their inference provider.

Product
Claude
Surface
Desktop
Department
IT and admins
Related links
Share

You can now choose Claude Platform on AWS or Claude Models on Google Cloud (Anthropic managed) as your inference provider. To start, set inferenceProvider to anthropicAws or anthropicGoogleCloud.

Both providers are available starting in Claude Desktop version 19.9903.0 for organizations that run Claude Desktop on third-party (3P), which routes model inference through a provider you configure. See the docs for more details.

Earlier updates

Dec 10, 2026
Dec 9, 2026
All updates