BetaDec 17, 2026

Dictate with quick write

Quick write, now rolling out in beta, lets you dictate with Claude in other apps on macOS, Windows, and Linux (X11), and what you say is typed where your cursor is.

Product
Claude
Feature
Voice
Surface
Desktop
Account type
Individual
Related links
Share
A dictation bar listening below an email draft, with typed words ending at a blue text cursor

In Claude Desktop for macOS, Windows, and Linux (X11), you can now dictate with Claude into other apps on your computer. Quick write is rolling out in beta on Free, Pro, Max, and Ultra plans.

To start, in Claude Desktop go to Settings > Desktop app and, under Quick write, turn on Dictate anywhere. On macOS, allow Accessibility and Microphone access when asked. On a computer with a Claude device policy, quick write stays off until an admin turns it on.

Then hold Right Command on macOS, or Right Ctrl on Windows and Linux, and say what you want to write, the way you'd normally talk. Quick write cleans up what you say by default, so you can correct yourself as you talk, and you can turn off Clean up dictation to get your exact words. The text is typed where your cursor is, so you can dictate a long email right in the draft.

Earlier updates

Dec 16, 2026
All updates