DeprecatedDec 11, 2026

Dispatch in Claude Cowork is now retired

Dispatch in Claude Cowork is now retired, and you can still save your Dispatch data from the Claude Desktop app for a limited time.

Product
Claude
Surface
Desktop
Related links
Share

Dispatch in Claude Cowork is now retired for everyone. Claude Cowork can now run in the cloud, so you can start and check on tasks from web, desktop, or mobile without Dispatch. You can no longer send Dispatch messages, and scheduled tasks created in Dispatch no longer run on your computer.

To keep working from your phone, use Cowork in the cloud or Projects (beta) on eligible plans.

Your Dispatch memory and chats don't move on their own. Where your organization allows it, you can download your Dispatch memory, chats, and task list on any plan, or copy them to a private project on Pro, Max, and Ultra plans.

To save your data, open Settings > Desktop app on the computer you used with Dispatch. The options stay for at least 30 days after your retirement notice appeared.

Earlier updates

Dec 11, 2026
Dec 10, 2026
Dec 9, 2026
All updates