Dec 2, 2026

People you share Claude Docs with can now export them

People can now export most Claude Docs you share with them at any access level, including people outside your organization.

Product
Claude
Feature
Artifacts
Related links
Share

People you share docs with in Claude Docs can now export most of them, so viewers, commenters, editors, and people you invite from outside your organization can all save a copy. To export a doc, click Export and pick Word, PDF, Markdown, HTML, plain text, or Google Docs.

Claude Docs is available on Free, Pro, Max, Ultra, Team, and Enterprise plans. See the Help Center for more details.

Earlier updates

Dec 2, 2026
Dec 1, 2026
Nov 30, 2026
All updates