Claude Docs, Slides, and Design are now out of beta

All three are now on every plan, including Free, and standalone Claude Design folds into Claude by December 14.

Related links
Share
Claude sidebar on a Free plan beside a chat with Docs, Slides and Design files

Claude Docs, Claude Slides, and Claude Design are now out of beta and available on every plan, including Free.

Artifacts now support customer-managed encryption keys, admins choose which artifact templates their organization uses, and you can share with people outside your organization if your admin allows it. On Enterprise, Docs, Slides, and Design turn on by default on October 15.

Claude Design has also moved into Claude. The standalone site at claude.ai/design stays up until December 14, 2026.

Earlier updates

Oct 7, 2026
Oct 6, 2026
Oct 5, 2026
All updates