DeprecatedNov 23, 2026

Earlier Claude Security version retires

The earlier version of Claude Security is retired, and most Enterprise projects have moved automatically to the latest version.

Department
Security
Account type
Enterprise
Share

The earlier version of Claude Security is retired, so you can no longer open it or start scans there. Most projects in Claude Enterprise organizations have moved automatically to the latest version, which is in public beta and scans repositories as code changes. Some projects weren't moved, including ones you had archived.

Findings are copied with their status, but scan history and schedules aren't. Members with View all projects can now see moved projects that were private. If a project arrives paused, its owner can click Resume scans. Resuming turns on continuous monitoring, and projects that had a schedule on normally start it by themselves, both charged at token cost.

Webhooks other than Slack get a new signing secret and signature format, so update any receiver that checks signatures or its messages are dropped. Organization-wide webhooks aren't copied, so an organization owner creates them again on the Webhooks page. Moved projects and findings have new IDs in the API. If a project hasn't moved, contact your account team.

Earlier updates

Nov 23, 2026
Nov 20, 2026
All updates