Explore the Anthropic Economic Index from inside Claude

A new connector lets anyone ask Claude how AI is being used across occupations, tasks, and places.

Product
Claude
Feature
Plugins
Share
A Claude chat using the Anthropic Economic Index answers that tasks from computer and math work lead

You can now explore the Anthropic Economic Index by asking Claude, with questions like which occupations use AI the most, or what kinds of tasks teachers use Claude for.

The index measures how AI is actually being used in the economy, and the connector gets you to that data in plain language, without downloading a dataset or writing analysis code.

Find the connector in claude.ai. The full datasets stay freely available on our website.

Earlier updates

Jul 21, 2026
Jul 16, 2026
Jul 14, 2026
Jul 10, 2026
All updates