Highlight part of a draft and Claude edits it right there

Drafts open beside your chat. Mark the part you want changed, type the change, and Claude edits that spot.

Product
Claude
Feature
Artifacts
Share
A draft in the side panel with one passage tinted and a one-line edit bar typed above it

A draft Claude writes in chat or Cowork, such as a report, a plan, or a brief, opens next to the conversation. Select the passage you want to change and say what you want, and Claude changes that spot and leaves the parts you liked alone.

You don't have to switch apps or describe which paragraph you mean.

Earlier updates

Jun 11, 2026
Jun 9, 2026
Jun 8, 2026
Jun 2, 2026
Jun 1, 2026
All updates