Jun 2, 2026

Claude Enterprise per-seat activation credits

Eligible new Claude Code and Claude Cowork users on usage-based Claude Enterprise plans now get $1,000 in usage credits each.

Account type
Enterprise
Share

Each eligible user on a usage-based Claude Enterprise plan now gets $1,000 in usage credits when they send their first Claude Code or Claude Cowork message, if they haven't used either on a Claude Enterprise plan before.

The credits pay only for that user's Claude Code and Cowork usage, and they're used before metered billing. The promotion runs June 2 to July 2, 2026, for up to 10,000 seats per organization.

Organizations are enrolled automatically, with no admin setup. The credits expire 90 days after they're issued, and once they're used up, usage bills as normal.

Terms apply.

Earlier updates

Jun 2, 2026
Jun 1, 2026
May 29, 2026
May 28, 2026
All updates