BetaNov 20, 2026

Enterprise Admin Console adds Claude Code and Claude for Excel, PowerPoint, Word, and Outlook

Admins who manage Claude Desktop from the Enterprise Admin Console can now manage Claude Code and Claude for Excel, PowerPoint, Word, and Outlook there, in beta.

Surface
Desktop
Department
IT and admins
Account type
API
Share

Admins can now turn on sign-in for Claude Code and for the Claude for Microsoft 365 add-ins in the same console they use for Claude Desktop.

Developers sign in to the organization from Claude Code in the terminal or VS Code, and Claude Code applies the console settings as managed settings. While developers are signed in, Remote Control, cloud sessions, voice mode, and connectors from their claude.ai account aren't available.

Admins also manage the add-in's settings in the console. Signing in to the organization from Claude Code or the add-in is off until an admin turns it on. Console setup for these products is in beta for organizations that Anthropic has set up on the Enterprise Admin Console.

The console can't require developers to sign in from Claude Code. If a computer already has any Claude Code managed setting, Claude Code there ignores the console unless those settings name your organization.

You can require sign-in with a settings file on a developer's computer, but that settings file stops Claude Desktop on the same computer.

Add-in settings apply only to members who sign in to this organization. Members can change the add-in's connection or log in with another paid account. If a member logs in with a personal plan, for example, prompts and document content go to Anthropic. The add-in doesn't support Bedrock Mantle or custom Bedrock base URLs.

Earlier updates

Nov 20, 2026
Nov 19, 2026
Nov 18, 2026
Nov 17, 2026
All updates