Sep 1, 2026

Enterprise Frontier Safeguards announced

Eligible enterprises can now request access to Enterprise Frontier Safeguards, which starts rolling out later this fall and will store data in cloud infrastructure they control.

Department
Security
Account type
EnterpriseAPI
Related links
Share

Eligible customers can now request access to Enterprise Frontier Safeguards (EFS). When it's ready, it will combine the privacy of zero data retention with safeguards for detecting misuse, and it will store data in cloud infrastructure you control.

Until EFS is ready, eligible customers get zero data retention on Claude Fable 5 and Claude Fable 5.1. To start, request access with the form in the announcement.

Earlier updates

Sep 1, 2026
Aug 28, 2026
Aug 27, 2026
Aug 26, 2026
All updates