BetaDec 17, 2026

Offer zero data retention with Enterprise Frontier Safeguards to your eligible customers

Companies building products on Claude can now offer their eligible customers zero data retention with Enterprise Frontier Safeguards, now in beta.

Department
Security
Account type
API
Related links
Share

Companies building products on Claude can now offer their eligible customers zero data retention (ZDR) with Enterprise Frontier Safeguards (EFS), available today in beta. Your customers can get access to our most capable models in your products with ZDR and automated safety monitoring to help detect sophisticated misuse.

EFS is now in beta on the Claude Platform, Claude Platform on AWS, Amazon Bedrock, and Claude on Google Cloud. Support for Microsoft Foundry is coming soon.

Companies eligible to offer EFS ZDR will be notified with instructions on how to get started. Read the developer docs to learn how to set it up.

Earlier updates

Dec 17, 2026

Dictate with quick write

Quick write, now rolling out in beta, lets you dictate with Claude in other apps on macOS, Windows, and Linux (X11), and what you say is typed where your cursor is.

A dictation bar listening below an email draft, with typed words ending at a blue text cursor
Dec 16, 2026
All updates