BetaNov 23, 2026

Enterprise Frontier Safeguards (EFS) is now in public beta

EFS provides detection of sophisticated misuse, while remaining compatible with zero data retention (ZDR): neither Anthropic nor any cloud providers retain enterprises' data.

Department
Security
Account type
API
Related links
Share
Diagram comparing legacy ZDR with EFS ZDR, which adds automated safety monitoring across requests

Customers who rely on legacy ZDR are protected by Claude's classifiers: our real-time safeguards that screen individual requests to assess whether they might cause harm. But sophisticated attacks generally occur across multiple queries—and any single request might, in isolation, look harmless.

To catch attacks like these, we use a second defensive layer, known as automated safety monitoring. This layer looks for patterns of misuse across many requests. Through EFS, Anthropic can provide automated safety monitoring without storing any customer data. Instead, our automated safety monitoring system analyzes data stored entirely on infrastructure controlled by our customers.

When automated safety monitoring finds a risk, it creates a Safety Case for you to review. These cases can be read from your cloud storage or through an API, and can be integrated with security information and event management systems. They do not include inputs and outputs.

With EFS, you bring your own storage for storing inputs and outputs. Neither Anthropic nor your cloud provider keeps a copy of your data once it is delivered to storage you control. This provides you the following guarantees:

  • Zero data retention. Neither Anthropic nor your cloud provider retains your data. You bring your own storage and store your own data. Inputs and outputs are deleted promptly after they're written to your own storage. You configure your own access policies and audit logging, and encrypt safety data with your own keys.
  • No operator human review. Neither Anthropic nor your cloud provider personnel access your inputs and outputs. Only automated safety monitoring can access this data.
  • We never train on your data. Inputs and outputs are used only for automated safety monitoring, never for model or classifier training.

These apply once EFS is live with your own bucket. On the Claude Platform, a new bucket usually takes effect within 10 minutes, but it can take longer, and until then data might go to Anthropic-managed storage. On Amazon Bedrock, EFS is only live once you connect your own Amazon S3 bucket. Until then, Bedrock stores copies of your prompts and responses in storage AWS manages.

On the Claude Platform, EFS covers Messages API requests, and doesn't cover data other features store, such as code execution containers and Files API uploads. The Batch API and Claude Managed Agents aren't supported.

EFS is in public beta for eligible enterprise customers, for your organization's internal use only, on the Claude Platform, Claude Platform on AWS, Amazon Bedrock, and Claude on Google Cloud. Support for EFS in Microsoft Foundry is coming soon. Organizations with HIPAA readiness turned on can't get EFS.

You can use Amazon S3 or Google Cloud Storage in your own account for your storage, depending on where you use Claude. Your cloud provider bills you for that storage as usual, including reads, writes, and key operations (plus any applicable network transfer).

Earlier updates

Nov 23, 2026
Nov 20, 2026
All updates