BetaJun 18, 2026

Give teams access to connectors automatically through your identity provider

Admins authorize a connector once and teams get access on first login through their IdP groups. Okta comes first.

Product
Claude
Department
IT and admins
Account type
TeamEnterprise
Share
Connector details with managed authorization on, over its setup step showing Okta connected

Admins can now provision MCP connectors for the whole organization through their identity provider, starting with Okta. You authorize a connector once. Teams then get access through their existing IdP groups and roles, and they find the connector in place the first time they open Claude.

You can also require that a connector only ever connects through the IdP, which keeps personal accounts out of work tools.

Enterprise-managed authorization is in beta on Team and Enterprise plans, and you need to apply for access.

Earlier updates

Jun 18, 2026
Jun 17, 2026
Jun 15, 2026
Jun 12, 2026
Jun 11, 2026
Jun 9, 2026
All updates