Enterprise-managed authorization for connectors is now generally available

Central authorization for MCP connectors leaves beta and adds support for Datadog, Notion, and Slack.

Product
Claude
Department
IT and admins
Account type
TeamEnterprise
Share
Enterprise-managed authorization is generally available

Admins can now provision MCP connectors through their identity provider, and it's generally available. People get connector access automatically on first login, and IT controls it in the system it already runs, starting with Okta.

It supports Datadog, Notion, and Slack, alongside Asana, Atlassian, Canva, Figma, Granola, Linear, and Supabase.

Earlier updates

Aug 21, 2026
Aug 20, 2026
Aug 19, 2026
All updates