BetaNov 5, 2026

The security center is now available in beta for Claude Enterprise

A new page in Organization settings shows each control's current value, the recommended value where there is one, and where to change it. In beta.

Product
Claude
Account type
Enterprise
Share
The security center compares your Claude settings with our recommendations

The security center, a new page in Organization settings, is now available in beta for Claude Enterprise. It shows Claude's security settings for chat, Cowork, and Claude Code on one page and compares them with Anthropic's configuration best practices.

For each control you see the current value, the recommended value where there is one, and a link to the setting.

Owners and the Primary Owner can open the page. They can work through a review together with attestations, recording each control's state and accepting risks in one place, and download the page as a report for auditors.

Organizations with the Compliance API can read the same results through the API. The security center is guidance, not a certification or a guarantee of compliance with any law or standard.

Earlier updates

Nov 5, 2026
Nov 4, 2026
Nov 3, 2026

Plugins auto-connect at Claude login

In beta, plugins an admin sets up now connect automatically on eligible plans when members with a matching email log in to Claude, if the plugin's MCP server accepts Claude as a trusted issuer, with no sign-in page or re-authorizing.

Nov 2, 2026
All updates