More visibility and control over Claude spend for admins

Enterprise admins get usage and cost by group and user, new Claude Code value and usage tabs, and spend alerts.

Account type
Enterprise
Share
Admin Notifications, Updates tab: Approaching spend limit at 90%, with Dismiss and Manage

New analytics and cost controls are now available for Claude Enterprise:

  • Usage and cost by group and user. The analytics dashboard shows output such as artifacts created, files edited, and skills and connectors used, next to what it cost. You can filter by your SCIM groups.
  • Claude Code value and usage tabs. The value tab estimates productivity lift, cost per commit, and annual value.
  • Questions in plain language. Ask which teams doubled their usage this month and get charts you can export.
  • Spend alerts. Admins are notified at 75% and 90% of an organization spend limit. Users are notified in the app at 75% and 95%, and can request an increase without leaving Claude.

The same data is available through the Analytics API, and the Admin API lets you script spend limits across many groups.

Earlier updates

Jul 1, 2026
Jun 30, 2026
Jun 29, 2026
Jun 26, 2026
Jun 25, 2026
All updates