BetaDec 14, 2026

Tune code review with /eval-builder

/eval-builder, now in beta in Claude Code, shows which of your past bugs /code-review would have caught, so you can tune its rules.

Department
Engineering
Related links
Share
Claude Code terminal after /eval-builder, the Recall line reading 3 of 4 findings caught, on peach

You can now run /eval-builder to check how /code-review does on your own code, for example after a bug slips through review.

To start, run /eval-builder at your repository root. /eval-builder helps you build a test set from old pull requests that introduced bugs you later fixed, then runs /code-review on each pull request as it was at merge time and reports which bugs /code-review would have caught.

You can then add a rule to REVIEW.md for the bugs /code-review missed and rerun the eval to see whether the rule helped.

/eval-builder is in beta for eligible Claude subscriptions. Building a test set and running evals count toward your usage.

Earlier updates

Dec 14, 2026
Dec 13, 2026
Dec 12, 2026
Dec 11, 2026
All updates