Fifteen everyday apps now connect to Claude

Connect AllTrails, Instacart, Spotify, Uber, and eleven more of the apps you use outside work, on every plan.

Product
Claude
Feature
Plugins
Related links
Share

Connectors now reach apps you use outside work: AllTrails, Audible, Booking.com, Instacart, Intuit Credit Karma, Intuit TurboTax, Resy, Spotify, StubHub, Taskrabbit, Thumbtack, Tripadvisor, Uber, Uber Eats, and Viator.

Ask Claude to help plan a trip or a dinner with the apps you already use.

Once you connect a service, it's available in every conversation. Connectors are on all plans, and on mobile they're in beta.

Earlier updates

Apr 23, 2026