BetaDec 9, 2026

Explore is now in beta

Find and build on artifacts your coworkers share with the new Explore page, now in beta on web and desktop.

Product
Claude
Feature
Artifacts
Account type
TeamEnterprise
Share
Explore page with an "I'm in the mood for" menu open on team tools, above artifact cards

You can now find artifacts your coworkers share, like dashboards and calculators, on Explore. Use one as is, or choose Make your own to get a private copy you can change with Claude.

To list an artifact there, share it with your company and keep Show on Explore on. When a coworker makes their own version of your artifact, their version may include your artifact's files and any saved data that coworker can see.

Explore is in beta for eligible Team and Enterprise plans. It's on by default for Team. On Enterprise, it's off until an owner turns Explore on in Organization settings.

There's also a public Explore page. Anyone can browse the public page without logging in, but it isn't available in the EU or UK.

See the blog for more details.

Earlier updates

Dec 9, 2026
Dec 8, 2026
Dec 7, 2026
All updates