BetaJul 24, 2026

Let the API pick the fallback model after a refusal

The fallbacks parameter gains a default mode that applies our recommended fallback models by refusal category.

Feature
Safeguards
Department
Engineering
Account type
API
Share

Set fallbacks to "default" and the API retries a declined request on the fallback model we recommend for its refusal category, so you don't have to choose models or write retry logic. For categories with no recommended fallback, the refusal stands.

Server-side fallback is in beta, and this mode needs the server-side-fallback-2026-07-01 header.

Earlier updates

Jul 24, 2026
Jul 23, 2026
Jul 22, 2026
Jul 21, 2026
All updates