Nov 9, 2026

Fast mode is now available for Claude Fable 5.2

Up to 2.5 times the output speed at $16 and $80 per million input and output tokens.

Feature
Fast mode
Department
Engineering
Share

When you want Claude Fable 5.2 performance and more speed, Fast mode speeds up its output by as much as 2.5 times. It's the same model with a faster setup, so quality doesn't change, and it costs $16 and $80 per million input and output tokens.

Set speed: "fast" on a Messages API request, or run /fast while you're using Fable 5.2 in Claude Code 2.1.321 or later. On subscription plans it runs on usage credits, and a Team or Enterprise Owner has to turn it on first.

Earlier updates

Nov 9, 2026
Nov 6, 2026
Nov 5, 2026
All updates