BetaMay 12, 2026

Fast mode now supports Claude Opus 4.7

The fast mode research preview adds Claude Opus 4.7, with the same pricing, rate limits, and access as on Opus 4.6.

Feature
Fast mode
Department
Engineering
Account type
API
Share

Fast mode, the research preview that generates output much faster at premium pricing, runs on Claude Opus 4.7. Set speed: "fast" with model: "claude-opus-4-7" and send the fast-mode-2026-02-01 header.

Pricing, rate limits, and access are the same as for fast mode on Opus 4.6, and access is by waitlist.

Earlier updates

May 11, 2026
May 7, 2026
May 6, 2026
May 5, 2026
All updates