BetaMay 28, 2026

Fast mode for Claude Opus 4.8 is three times less expensive

Claude Opus 4.8 runs at 2.5x speed in fast mode, at a third of what fast mode cost on earlier models.

Department
Engineering
Related links
Share

Fast mode now supports Claude Opus 4.8 and runs the model at 2.5 times its normal speed. At $10 per million input tokens and $50 per million output tokens, it is three times less expensive than fast mode was on earlier models.

For now, it's a research preview and only on the Claude API. In Claude Code, /fast now runs on Opus 4.8 by default. Fast mode for Opus 4.6 is deprecated, so you'll need to move those requests to Opus 4.8 or Opus 4.7.

Earlier updates

May 28, 2026
May 27, 2026
May 21, 2026
May 19, 2026
May 13, 2026
All updates