DeprecatedOct 30, 2026

Fast mode for Claude Opus 4.8 ends on November 30

After removal, fast requests to Claude Opus 4.8 return an error. Migrate to Opus 5.5 to keep using fast mode.

Feature
Fast mode
Department
Engineering
Share

Fast mode for Claude Opus 4.8 ends on November 30, 2026. After that, requests to claude-opus-4-8 with speed: "fast" return an error, so any app sending them will start failing unless it changes.

To keep using fast mode, change the model to claude-opus-5-5 and leave speed: "fast" as it is.

Earlier updates

Oct 30, 2026
Oct 29, 2026
Oct 28, 2026
All updates