
Fast mode now runs on Claude Opus 5 in research preview on the Claude API, at $10 per million input tokens and $50 per million output tokens. In Claude Code, /fast applies to Opus 5 and Opus 4.8.
Fast mode now runs on Claude Opus 5 at $10 and $50 per million tokens. Fast mode requests to Opus 4.7 now return an error. Opus 4.7 still works at standard speed.

Fast mode now runs on Claude Opus 5 in research preview on the Claude API, at $10 per million input tokens and $50 per million output tokens. In Claude Code, /fast applies to Opus 5 and Opus 4.8.
Claude Opus 5 comes close to Claude Fable 5 at half the price, costs the same as Opus 4.8, and is the new default on Max.

Three new role-based Claude certifications are now available to Claude Partner Network members, joining Claude Certified Architect: Foundations.
Pick Claude Opus, Sonnet, or Haiku in voice mode, use connected tools like Gmail and Slack, and speak in more languages.

Claude Security now runs in Claude Code as a beta plugin that finds and verifies vulnerabilities, then drafts patches for you to apply.

A new connector lets anyone ask Claude how AI is being used across occupations, tasks, and places.

You can now record your screen in Claude Cowork while you do a task, and Claude turns the recording into a skill that repeats your steps.
You can now buy a new Team plan with as few as two seats, down from five, so a small team can get a business plan.
In beta on Mac, Claude can now use logins stored in 1Password to finish browser tasks that need a sign-in, without seeing the password.
