Fast mode for Claude Opus 5.5 leaves research preview

You no longer need to request access, and fast mode for Claude Opus 5.5 reaches Microsoft Foundry.

Feature
Fast mode
Department
Engineering
Account type
API
Share
Python code card sets speed="fast" on Opus 5.5; a Foundry JSON body uses claude-opus-5-5-fast

You can now use fast mode with Claude Opus 5.5 without asking for access. The research preview is over for this model, so the fast-mode-2026-02-01 beta header is no longer needed, though nothing breaks if your code still sends it.

The Start, Build, and Scale usage tiers each get a default fast mode rate limit for Opus 5.5. Opus 5.5 fast mode also reaches Claude in Microsoft Foundry, for deployments hosted on Azure.

On Claude Opus 5 and Claude Opus 4.8, fast mode is still a research preview, so keep the beta header on requests to those two models.

Earlier updates

Oct 15, 2026
Oct 14, 2026
Oct 9, 2026
Oct 8, 2026
All updates