Files API, Skills API, and Enterprise user management are now out of beta

The Files API, the Skills API, and Enterprise user management are now stable APIs.

Account type
EnterpriseAPI
Share
Python diff moving Files and Skills API calls off client.beta

The Files API, the Skills API, and Enterprise user management are now out of beta, so you can build on all three as stable APIs.

Requests to /v1/files and /v1/skills no longer need beta headers, though requests that still send them keep working. The Admin API's group and custom role endpoints no longer need the ce-user-management header.

Files also gain page-based pagination and an optional expiration, after which the file's content can't be retrieved through the API.

Earlier updates

Aug 19, 2026
Aug 18, 2026
Aug 13, 2026
Aug 12, 2026
Aug 11, 2026
All updates