Transfer files with connectors

Now generally available, you can ask Claude to send your files to supported connected apps and save files from those apps.

Feature
Plugins
Related links
Share

You can now ask Claude to send a file to a connected app, or save a file the app offers, like putting a deck Claude made into your cloud storage. It works with directory connectors whose developers have added file support, and Claude asks before it sends the first file to each app.

File transfers are generally available on the web, Claude Desktop, iOS, Android, and Claude Code, except Claude Code on the web. They're on for Pro, Max, and Ultra plans. On the Free plan, they work in chats only and are still rolling out. On Team and Enterprise plans, they stay off until an owner turns them on.

Earlier updates

Dec 18, 2026
Dec 17, 2026
All updates