Eleven partner connectors are now in the connector directory and the Claude for Financial Advisors plugin, covering areas such as research, fund data, alternatives, planning, and meeting context.
11 partner connectors for Claude for Financial Advisors
Eleven partner connectors are listed in the connector directory and included in the Claude for Financial Advisors plugin, covering areas such as research, fund data, alternatives, planning, and meeting context.
Earlier updates
A new GSA agreement gives government partners 40% off Claude
The discount covers Claude Enterprise, Claude for Government, and the Claude API, and extends to state, local, tribal, and territorial governments.
Claude Tag analytics show which skills get used
A new Skills view shows how often Claude runs each attached skill in Slack channels, so you can see which skills are earning their place in your spend.
Type ultrathink to run one turn at xhigh effort
In the terminal, ultrathink can raise that turn to xhigh effort on supported models without changing your session's setting.
Claude for Nonprofits adds a plugin for fundraising, marketing, and hiring
A set of skills and connectors built with about 30 nonprofits, installed automatically for nonprofits on Team and Enterprise at no added cost.

Unified Claude is now generally available
Unified Claude, one experience for chat and Cowork, is now generally available for Claude Enterprise organizations after a public beta.
Enterprise custom roles now cover cloud sessions and Remote Control
Owners can control access to Claude Code cloud sessions and Remote Control by role.
The Monitor tool is now supported on Amazon Bedrock, Google Cloud, and Microsoft Foundry
The tool that lets Claude watch logs and status as they change now works on all three clouds, and with telemetry off.
Claude Tag API is now available to manage Slack settings from code
New endpoints for Claude Enterprise let you read and change Claude Tag settings on channels and workspaces. In beta.