May 5, 2026

Ten ready-to-run agents for financial services

Agent templates for pitchbooks, KYC screening, month-end close, and more, as plugins or Claude Managed Agents cookbooks.

Feature
Plugins
Department
Finance
Related links
Share
Claude's plugin list with 10 finance agents: Pitch builder, KYC screener, Month-end closer and more

Firms can now start from a working agent for some of the most time-consuming work in financial services, such as building pitchbooks, screening KYC files, and closing the books at month-end. There are ten templates. Your team reviews and approves the work before it goes to a client or gets filed.

Each comes as a plugin for Claude Cowork and Claude Code on all paid plans, and as a cookbook for Claude Managed Agents if you want to run it programmatically. You'll find them in the financial services marketplace.

Earlier updates

May 4, 2026
Apr 30, 2026
Apr 28, 2026
Apr 23, 2026