Dec 1, 2026

Owners can now limit linked GitHub accounts in Claude Code on the web

In Claude Code on the web, Team and Enterprise Owners can now choose which GitHub organizations and personal accounts can be linked to their Claude organization.

Surface
Web
Department
IT and admins
Account type
TeamEnterprise
Related links
Share

Owners on Team and Enterprise plans can now choose which GitHub organizations and personal accounts can be linked to their Claude organization, so only the accounts they allow get linked for Claude Code on the web.

The setting is off by default. To turn it on, go to Organization settings > Git providers. See the Claude Code release notes for more details.

Earlier updates

Dec 1, 2026
Nov 30, 2026
All updates