BetaDec 17, 2026

Usage and estimated spend views are now available in Claude for Government

Organization Owners in Claude for Government can now see usage and estimated spend, and pull the same figures through the Analytics API, both in beta.

Product
Claude
Related links
Share
Diagram of usage and estimated spend split by member, product and model, out to CSV and an API

Organization Owners in Claude for Government can now open the Breakdown tab to see usage and estimated spend by member, product, and model, and download the figures as a CSV file. The tab is in beta, and nothing changes for members. Anthropic-managed seats show usage but no spend.

To bring usage and cost into your own tools, an admin can turn on the Analytics API under Settings > Config. The Analytics API is in beta and offers the same usage and cost endpoints as Claude Enterprise.

Tenant admins at eligible customers can see usage and estimated spend across their organizations on the Analytics page in the tenant admin portal. They can also create one tenant usage key that can read analytics across the organizations in their tenant. Both are in beta.

Earlier updates

Dec 17, 2026
Dec 16, 2026
All updates