Oct 27, 2026

A new GSA agreement gives government partners 40% off Claude

The discount covers Claude Enterprise, Claude for Government, and the Claude API, and extends to state, local, tribal, and territorial governments.

Account type
EnterpriseAPI
Share

Government agencies now get 40% off Claude Enterprise, Claude for Government, and the Claude API under a new agreement with the General Services Administration.

The discount applies when agencies buy from us directly today and through cloud providers in the coming months, and it extends to state, local, tribal, and territorial governments.

Agencies aren't bound by a minimum spend commitment and can pay for the usage they consume, so they can start without a large upfront commitment. A program to help agencies implement Claude follows in the coming weeks.

Earlier updates

Oct 26, 2026
Oct 23, 2026
Oct 22, 2026
All updates