Oct 29, 2026

Claude Haiku 5.5 replaces Haiku 4.5 in the model selector

Claude Haiku 4.5 is leaving the model selector for Free, Pro, and Max users today.

Product
Claude
Account type
Individual
Related links
Share
Claude model menu open with Haiku 5.5 checked under Opus 5.5, Effort and More models

We're removing Claude Haiku 4.5 from the model selector in chat, Claude Cowork, and Claude Design on the Free, Pro, and Max plans, including in Claude Desktop and Claude Mobile.

If Haiku 4.5 is your selected model, you're switched to Haiku 5.5, and nothing is deleted. Haiku 4.5 is still available in Claude Code, on Team and Enterprise plans, and on the Claude Platform API.

Earlier updates

Oct 29, 2026
Oct 28, 2026
Oct 27, 2026
All updates