HIPAA coverage for local Claude Code and Claude Cowork

Claude Code and Claude Cowork running locally can now be covered under Anthropic's business associate agreement on HIPAA-ready Enterprise plans, on request.

Account type
Enterprise
Share

On HIPAA-ready Claude Enterprise plans, Claude Code and Cowork running on a member's own computer can now be covered under Anthropic's business associate agreement (BAA) without zero data retention, and members can use Covered Models, such as Claude Fable 5, under the BAA.

This covers Claude Code (local mode) and Cowork (local mode), on the conditions in the article. Cloud sessions, IDE extensions, beta features, connectors, MCP servers, plugins, and skills aren't covered.

Coverage is available on request to organizations with an Anthropic account team. Ask your account team to make the HIPAA configuration available, then the Primary Owner applies it. The configuration applies to the whole organization, and the Primary Owner can't remove it.

Earlier updates

Oct 5, 2026
Oct 2, 2026
Oct 1, 2026
Sep 30, 2026
Sep 29, 2026
Sep 28, 2026
Sep 25, 2026
All updates