HIPAA configuration is now self-serve

Eligible admins on Claude Enterprise and the Claude Platform can review the BAA and enable HIPAA settings in one flow.

Account type
EnterpriseAPI
Share
Admin settings, Data and privacy: HIPAA configuration enabled with BAA and guide links

You can now get a Claude organization ready for HIPAA on your own. An eligible admin does it in one flow: review and accept the Business Associate Agreement, download the implementation guide, and enable the HIPAA configuration, which can't be turned off.

Healthcare providers, health plans, and data processors can get started without waiting on a separate process.

The flow exists in both Claude Enterprise and the Claude Platform (API). Not every feature is covered, so check the lists in the Help Center and the API docs.

Earlier updates

Jul 10, 2026
Jul 9, 2026
Jul 8, 2026
Jul 7, 2026
Jul 2, 2026
Jul 1, 2026
All updates