In Home, admins on Team and Enterprise plans can now see what to do next for their organization on one page.
Home is generally available on Team and Enterprise plans, rolling out from December 14.
Home puts next steps for your organization on one page.
In Home, admins on Team and Enterprise plans can now see what to do next for their organization on one page.
Home is generally available on Team and Enterprise plans, rolling out from December 14.
Claude Enterprise admins can now manage their organization's plugins from their own tools and release pipelines with the generally available Plugins API.
You can now move your own chats into your private projects, in beta on Pro, Max, and Ultra plans.
In the Claude app for iPhone, iPad, and Android, you can now ask Claude for a personal Home Screen widget, in beta on Pro, Max, and Ultra plans.

Admins at eligible Claude Enterprise organizations can now turn on Auto, a model router in beta that picks the model and effort level for each new chat in the unified Claude experience.

You can now ask Claude why a build failed in VS Code without copying the terminal output into your prompt.

Developers can now pick up where they left off in Claude Code, and admins get new controls for Claude Code and Claude Desktop on third-party (3P).
Dispatch in Claude Cowork is now retired, and you can still save your Dispatch data from the Claude Desktop app for a limited time.
Uptime on the Claude status page is now calculated from the share of requests that succeed, reported separately for each Claude API model class, claude.ai, and Claude Code.
