BetaDec 14, 2026

Ask Claude for a Home Screen widget

In the Claude app for iPhone, iPad, and Android, you can now ask Claude for a personal Home Screen widget, in beta on Pro, Max, and Ultra plans.

Product
Claude
Surface
Mobile
Account type
Individual
Share
Blue meeting widget, Budget review in 24:56 with Join, on a plain phone screen, on sage green

You can now ask Claude in a chat to make a widget for your Home Screen. To get started, update the app.

After you allow access, the widget can use a connector or websites and ask Claude, even when the app is closed. Asking Claude counts toward your usage limits, then uses credits if they're on.

Widgets are in beta in the Claude app for iPhone and iPad on iOS 26.4 and later, and Android 12 and later, for Pro, Max, and Ultra plans.

Update, December 21: On iPhone and iPad, you can now add a widget to your Lock Screen and run its main action, like logging a glass of water, from Control Center, a Lock Screen button, or the Action button. If a widget doesn't have a Lock Screen version or a control, ask Claude to add one.

Earlier updates

Dec 14, 2026
Dec 13, 2026
Dec 12, 2026
Dec 11, 2026
All updates