Long idle conversations get summarized in VS Code and the desktop app

Conversations of 200K tokens or more left idle for about an hour are summarized, so your next message sends the summary.

Surface
DesktopIDE
Department
Engineering
Related links
Share
VS Code panel: an idle chat was compacted using a summary written while you were away

Idle compaction also runs in the VS Code extension, and in Claude Desktop's Code tab for sessions on your machine or over SSH.

Leave a conversation of 200K tokens or more idle for about an hour and it gets summarized, so if the prompt cache has expired, your next message sends the summary instead of the whole conversation.

You'll see a notice that says a summary written while you were away. To turn it off, set idleCompaction to false in settings.json.

Earlier updates

Oct 30, 2026
Oct 29, 2026
Oct 28, 2026
All updates