In-app surveys ask your team how Claude is helping

Now generally available for Claude Enterprise. Members see a short card at a natural break, and admins choose the questions and who gets them.

Department
IT and admins
Account type
Enterprise
Share
In-app surveys ask your team how Claude is helping

In-app surveys are now generally available for Claude Enterprise. Members see a short card at a natural break in their work: after a reply in chat, between tasks in Cowork, or after Claude finishes responding in Claude Code.

The default questions focus on value, such as the most valuable thing someone has done with Claude recently and what would break or slow down first if the team lost access tomorrow. Admins can change or remove questions and choose who gets a survey, when it runs, and where it appears.

Responses appear as they arrive and export as a CSV, with each person's email. Surveys can now be enabled for organizations that use customer-managed encryption keys, but aren't currently available with a HIPAA configuration.

Earlier updates

Oct 28, 2026
Oct 27, 2026
Oct 26, 2026
Oct 23, 2026
All updates