BetaAug 5, 2026

Your security tools can now check prompts before they reach Claude

Each governed prompt in claude.ai, Cowork, and Claude Code waits for your AI security server's allow or deny verdict.

Department
Security
Account type
Enterprise
Share
Inference hooks settings with Enforce verdicts on, sending prompts to your endpoint first

Your data loss prevention tools can now check prompts before they reach Claude.

Point Claude at your organization's AI security server and each governed prompt across claude.ai, Cowork, and Claude Code is held for the server's allow or deny verdict, using the policies your compliance team already has.

Requests are signed, failure handling is configurable, and every denial lands in the compliance Activity Feed. Inference hooks are in beta for Enterprise organizations, and setup needs the Owner or Primary Owner role.

Earlier updates

Aug 3, 2026
Jul 28, 2026
Jul 24, 2026
Jul 23, 2026
All updates