BetaDec 4, 2026

Inference hooks can now check uploaded files

File checks, now in beta for Inference hooks, let your organization's endpoint deny covered file uploads in claude.ai before Claude stores them.

Product
Claude
Department
Security
Account type
Enterprise
Share

Inference hooks can now check files uploaded in chats and classic projects in claude.ai. Your organization's endpoint can use a file's details, Microsoft sensitivity label, or content to allow or deny it before Claude stores it.

File checks are in beta on Claude Enterprise and off by default. An Owner turns on Check files in Organization settings > Data and privacy > Inference hooks. See the docs for more details.

Earlier updates

Dec 4, 2026
Dec 3, 2026
Dec 2, 2026
All updates