Inference hooks, which check prompts before they reach Claude, are now out of beta

Inference hooks are now out of beta for Claude Enterprise organizations.

Department
Security
Account type
Enterprise
Share
Inference hooks admin page under Data and privacy, with Enforce verdicts switched on

Inference hooks are now out of beta for Claude Enterprise organizations. They send each governed prompt to an AI security server that you or your security vendor run, and wait for an allow or deny verdict before inference starts.

A denied request never reaches the model, and the person who sent it sees the reason your server gave.

The hook runs on Anthropic's servers, so it applies across supported Claude products with nothing to install on anyone's device. Shadow mode, a rollout percentage, and role exclusions let you turn enforcement on at your own pace. Owners and Primary Owners configure it.

Earlier updates

Oct 20, 2026
Oct 19, 2026
Oct 15, 2026
Oct 14, 2026
All updates