BetaNov 24, 2026

Install Claude artifacts as apps

Install a Claude artifact as a desktop app on Mac or Windows, with its own icon and window, now in beta.

Product
Claude
Feature
Artifacts
Surface
Desktop
Related links
Share
Artifact menu open on Install as app, beside a Team planner artifact in its own app window

Installing a Claude artifact as a desktop app is now rolling out in beta. To install one, select Install as app in the artifact's menu.

Installing is available on all plans in Claude Desktop on Mac and Windows. On Team plans, it's on by default, though some organizations start with it off. On Enterprise plans, it's off until an Owner turns it on. On both, full access to the computer is off until an admin turns it on.

Organizations with HIPAA-ready configurations or hybrid deployments can't install artifacts as apps, and installed apps aren't covered by zero data retention.

Earlier updates

Nov 24, 2026
Nov 23, 2026
All updates