Interactive connectors can now open the whole tool in Claude

Where a connector supports it, interactive connectors can now open the whole tool in Claude, beside your conversation or in full screen, and Claude can make changes in it.

Product
Claude
Feature
Plugins
Share

Where a connector supports it, you can now open the whole tool in Claude, beside your conversation or in full screen, instead of a small live view.

Ask Claude to change a page, row, or file you have open, and the change appears in the tool as Claude makes it. You approve those actions the same way you approve a connector's.

You can also open a connected tool directly, without writing a prompt, and pin the ones you use most to your sidebar and the + menu.

This update is rolling out on the web and in the Claude desktop app on all plans, as part of the new Claude that brings chat and Cowork together, so you'll see it once your account has the new Claude. Admins can restrict a connector's tools the same way they do today.

Interactive connectors run on MCP Apps. Support for more of that extension, including app tools and embedded sites, is now in public preview for developers.

Earlier updates

Nov 10, 2026
Nov 9, 2026
Nov 6, 2026
All updates