Intuit QuickBooks in Claude is now available

You can now add Intuit QuickBooks in Claude, a plugin for categorizing transactions, reconciling accounts, and managing bills in QuickBooks.

Product
Claude
Feature
Plugins
Related links
Share

You can now categorize QuickBooks transactions, match them to invoices and bills, reconcile accounts against bank statements, and pull profit and loss or cash flow. To start, go to Plugins, search for QuickBooks, select Intuit QuickBooks, and click Add.

It's available on all plans in the US, on web and desktop. You control when Claude asks before making changes in QuickBooks, and some settings let it make changes without asking.

Earlier updates

Dec 8, 2026
Dec 7, 2026
Dec 4, 2026
Dec 3, 2026
Dec 2, 2026
All updates