BetaDec 9, 2026

IP Allowlist API is now available in beta

Claude Enterprise and Claude Console organizations can now manage their IP allowlist with the Admin API, in beta.

Account type
EnterpriseAPI
Related links
Share

You can now read and replace your organization's IP allowlist through the Admin API. To start, read the current list with GET /v1/organizations/ip_allowlist and the admin-ip-allowlist-2026-10-22 beta header, as the IP Allowlist API docs show.

The IP Allowlist API is in beta for eligible Claude Enterprise and Claude Console organizations, and it may change during the beta.

Earlier updates

Dec 9, 2026
Dec 8, 2026
All updates