BetaNov 5, 2026

Set up your own IP allowlist in the Claude Console

Refuse requests to covered services from addresses not on your list, which limits where a leaked API key can be used. In beta.

Department
Security
Account type
EnterpriseAPI
Share
Claude Console Security page with the IP allowlist on, listing three allowed addresses

You can now limit where your organization's API keys work by setting up an IP allowlist in the Claude Console. If a key leaks, requests to covered services from addresses outside your list are refused, which makes the key much harder to use. Add IPv4 and IPv6 addresses or CIDR ranges, up to 1,000 per organization.

An allowlist limits where a key works but not for how long, so pair it with a short key expiration or Workload Identity Federation. IP allowlists are in beta, and Claude Enterprise admins can manage their own the same way, without going through Anthropic.

Earlier updates

Nov 5, 2026
Nov 4, 2026
Nov 3, 2026

Plugins auto-connect at Claude login

In beta, plugins an admin sets up now connect automatically on eligible plans when members with a matching email log in to Claude, if the plugin's MCP server accepts Claude as a trusted issuer, with no sign-in page or re-authorizing.

All updates