Nov 17, 2026

Latest release channel in Claude Desktop

Opt in to Latest in Claude Desktop to get more frequent builds, with fixes and improvements sooner than on Stable.

Product
Claude
Surface
Desktop
Related links
Share
Claude Desktop settings, System page, Release channel menu open with Latest checked

You can now switch Claude Desktop to Latest, a release channel that gets fixes sooner than Stable, which stays the default. Latest is available in Claude for Mac and Claude for Windows, except on Microsoft Store installs and computers where IT has set a Claude policy.

To switch, set the release channel to Latest in the desktop app's settings. These builds can be less reliable.

If you switch back to Stable, the app keeps its Latest build until a newer Stable release comes out, and until then you don't get Stable updates, including any security fixes.

Earlier updates

Nov 17, 2026
Nov 16, 2026
Nov 13, 2026
Nov 12, 2026
All updates