Claude now connects to legal software with 20+ connectors and 12 plugins

New connectors reach the legal software stack, and 12 practice-area plugins package the tasks lawyers run most.

Product
Claude
Feature
Plugins
Department
Legal
Share

More than 20 new MCP connectors now link Claude to the software legal teams already rely on, from contract lifecycle systems and research platforms to document management and e-discovery.

On top of them sit 12 practice-area plugins, one per legal role. A plugin begins with a short setup interview, where it picks up your playbook, escalation chain, risk calibration, and house style.

The connectors and plugins are open source and available in Claude Cowork. Enterprise admins enable them in workspace settings.

Earlier updates

May 12, 2026
May 11, 2026
May 7, 2026
May 6, 2026
All updates