BetaSep 17, 2026

The Life Sciences Verification Program opens to teams and institutions

Life science teams can register interest, and once verified can apply for models with safeguards that are more permissive for biology work.

Feature
Safeguards
Account type
TeamEnterpriseAPI
Related links
Share

Life science teams can now register interest, and once verified can apply for access to Claude Mythos, Opus, and Sonnet models with safeguards that are more permissive for biology work, like drug discovery, research biology, clinical development, and manufacturing. Grants work across Claude Science, claude.ai, Claude Code, and the API.

Standard Use grants cover most life science work for a whole team and renew yearly. High-risk Use is an add-on grant for a single project that renews every six months.

High-risk grants for Claude Mythos are limited to a small set of organizations. The program is in beta for teams and institutions, and all other safeguards, such as cyber classifiers, stay in place.

Earlier updates

Sep 17, 2026
Sep 16, 2026
Sep 15, 2026
Sep 14, 2026
All updates