BetaNov 17, 2026

Linked billing is now available in beta

In beta, products built on the Claude API can now bill a customer's usage to that customer's Claude Platform organization, if both organizations pay Anthropic directly and the customer's admin approves.

Account type
API
Share

Products built on the Claude API can now bill a customer's usage to that customer's Claude Platform organization, with no API key to paste. Linked billing is in beta for requests to /v1/messages and /v1/chat/completions, when both the customer's organization and the product's organization pay Anthropic directly.

Message Batches and billable code execution can't bill the customer. Someone with the Admin or Billing role in the customer's organization approves the link on an Anthropic-hosted page.

Linked requests run in the product's organization, so its rate limits, data retention, and encryption keys apply, and the customer's own arrangements, like IP allowlists and zero data retention, don't.

Customers who need HIPAA, FERPA, or customer-managed key coverage shouldn't link. Under the linked billing terms, Anthropic may share the customer's name, email, organization name, and similar information with the product.

The product chooses on each request who pays, though it may bill a customer only for requests that customer directs. If a customer-paid request can't be billed to that customer, Anthropic refuses the request instead of billing the product.

Some promotional credits can't pay for these requests. Customers can set a monthly spend limit, which isn't exact, for each product and unlink at any time. Anthropic uses list prices to measure progress toward a limit.

To start, builders create an OAuth app in the Claude Console and add billing_policy to the requests the customer pays for. Some other things aren't supported in beta.

Earlier updates

Nov 16, 2026
Nov 13, 2026
Nov 12, 2026
All updates