BetaNov 30, 2026

Local tools are now available in Claude Code cloud sessions

Claude Code cloud sessions can now run commands on your computer, in research preview on Pro, Max, and Ultra plans.

Surface
Desktop
Department
Engineering
Account type
Individual
Related links
Share

Claude Code cloud sessions can now work with files and run commands on your computer, while the Claude desktop app is open and connected there.

Local tool calls are in research preview on Pro, Max, and Ultra plans, on macOS and Linux. To start, turn on “Let cloud sessions run commands here in auto mode” in the desktop app and confirm. It needs “Let your phone and claude.ai start sessions here” on first.

In auto mode, cloud sessions run commands on your computer without asking each time. Auto mode reduces permission prompts but doesn't guarantee safety.

Earlier updates

Nov 30, 2026
Nov 24, 2026
All updates