Dec 8, 2026

Admins can now lock effort level in Claude Code

Admins can now lock the effort level for everyone in their organization in Claude Code through managed settings.

Department
IT and admins
Related links
Share
Claude Code managed-settings.json code card with lockedEffortLevel set to high

Admins can now lock one effort level for their whole organization in Claude Code, so everyone works at the level they choose. Add lockedEffortLevel to your managed settings with the level you want everyone to use.

The lock works in Claude Code 2.1.340 and later.

Earlier updates

Dec 8, 2026
Dec 7, 2026
All updates