BetaDec 3, 2026

Manage the Claude Platform with Terraform

The Anthropic Terraform provider is now available in beta, so you can manage Claude Platform resources as code.

Surface
CLI
Department
Engineering
Account type
API
Share

You can now manage Claude Platform resources as code with the Anthropic Terraform provider, in beta. Changes follow the same review, plan, and apply steps as the rest of your infrastructure.

The provider covers organization resources, such as workspaces, service accounts, and Workload Identity Federation issuers and rules. It also covers Claude Managed Agents resources, such as agents, environments, vaults, and skills.

Install the new official Terraform provider from the Terraform Registry with source = "anthropics/anthropic". You can find the source code in the GitHub repository. Resource types and arguments can change during the beta.

Earlier updates

Dec 3, 2026
Dec 2, 2026
Dec 1, 2026
All updates