Sep 10, 2026

Claude Managed Agents can now run routine tool calls automatically

Permission policies now include an automatic option: the server evaluates each agent or MCP tool call and runs it, denies it, or pauses for your approval.

Department
Engineering
Account type
API
Share

Claude Managed Agents can now keep moving on routine work and pause when the server can't decide. With the auto permission policy, the server evaluates each agent or MCP tool call and runs it, denies it, or pauses for your approval, and tool use events report how each call was evaluated.

You can step in from your terminal too. Version 1.32.0 of the ant CLI adds ant beta:sessions connect, which follows a session live and lets you send messages and allow or deny waiting tool calls. Pass --web to open the Console's session viewer, served locally.

Earlier updates

Sep 10, 2026
Sep 9, 2026
Sep 8, 2026
Sep 4, 2026
Sep 3, 2026
Sep 2, 2026
All updates