BetaMay 6, 2026

Build self-improving agents with dreaming in Claude Managed Agents

Claude Managed Agents can now use dreaming to review past sessions and saved memory, remove duplicates and outdated notes, and find patterns that help agents improve, in research preview.

Feature
Memory
Department
Engineering
Account type
API
Share
Dreaming helps Managed Agents learn from past sessions

Dreaming is now available in research preview for Claude Managed Agents, letting you build agents that improve themselves. It extends memory by reviewing an agent's past sessions alongside its memory store to find patterns, then produces a reorganized version of that memory.

Duplicate entries are merged and stale ones are replaced. Dreaming also surfaces patterns that a single session can't see, such as recurring mistakes or preferences shared across a team.

You choose how much control to keep: let dreaming update memory on its own, or review the changes before they're applied. Dreaming is a research preview behind the dreaming-2026-04-21 beta header, and you need to request access.

Earlier updates

May 6, 2026
May 5, 2026
May 4, 2026
Apr 30, 2026
Apr 28, 2026
Apr 23, 2026