BetaOct 9, 2026

Claude Managed Agents now supports dynamic workflows for large jobs

Claude Managed Agents can now take on work with many pieces by writing a program that sends out many agents in phases and merges the results.

Department
Engineering
Account type
API
Share

Claude Managed Agents now supports dynamic workflows, letting an agent take on work that comes in many pieces, such as a review of hundreds of documents.

The agent writes a program that sends many agents out in phases, then merges what they bring back. The server runs that program in the background as a workflow run.

Dynamic workflows are in beta on the Claude Platform under the managed-agents-2026-04-01 header. Turn them on by setting the agent's multiagent field to

{"type": "multiagent_20261001", "workflows": {"type": "enabled"}}

and use the system prompt to tell the agent when to start a run.

Each run reports through workflow_run.* events on the session's event stream.

Earlier updates

Oct 8, 2026
Oct 7, 2026
All updates