BetaApr 23, 2026

Memory is now available on Claude Managed Agents

Agents built on Claude Managed Agents can now keep what they learn in one session and use it in the next.

Feature
Memory
Account type
API
Related links
Share
Managed Agents session in the Console where the agent reads a team note from memory

Memory for Claude Managed Agents is now available in public beta, so your agents can carry what they learn from one session into the next instead of starting from zero each time.

Memory mounts onto a filesystem, and Claude reads and writes it with the same bash and code execution tools it already uses for agentic work. Memories are stored as files, so you can export them, manage them through the API, and decide what an agent keeps.

Other updates

Dec 22, 2026
Dec 21, 2026
All updates