BetaMay 6, 2026

Claude Managed Agents can now delegate to specialist agents and grade the work

A lead agent can now delegate to specialists, and a separate grader can hold the work to a rubric you write.

Department
Engineering
Account type
API
Share
Multiagent orchestration and outcomes reach public beta

Two ways to take on bigger jobs with Claude Managed Agents are now in public beta, under the standard managed-agents-2026-04-01 beta header.

  • Multiagent orchestration: a lead agent breaks the job into pieces and hands each one to a specialist with its own model, prompt, and tools. The specialists work in parallel on a shared filesystem, and you can trace which agent did what in the Claude Console.
  • Outcomes: you write a rubric for what success looks like. A separate grader checks the output against it in its own context window, says what needs to change, and the agent takes another pass.

Webhooks are supported too, so you can define an outcome, let the agent run, and get notified when it is done.

Earlier updates

May 5, 2026
May 4, 2026
Apr 30, 2026
Apr 28, 2026
Apr 23, 2026