BetaSep 28, 2026

Claude Managed Agents now works with NVIDIA OpenShell

NVIDIA OpenShell can now serve as the runtime for self-hosted sandboxes in Claude Managed Agents (public beta), controlling what an agent can access and do.

Account type
API
Related links
Share

Agents built with Claude Managed Agents already work in isolated sandboxes, and NVIDIA OpenShell can now serve as the runtime for a self-hosted one (public beta), so your team can limit what an agent can do and review what it did.

OpenShell is open source under the Apache 2.0 license and enforces rules outside the agent for the tools, files, network connections, and data it can reach. It blocks anything a rule doesn't allow and logs every decision.

NVIDIA is an investor in Anthropic.

Earlier updates

Sep 28, 2026
Sep 25, 2026
Sep 24, 2026
Sep 23, 2026
All updates