BetaJun 9, 2026

Run Claude Managed Agents on a schedule

Scheduled deployments start a new agent session on a cron schedule, with no scheduler for you to build or host.

Department
Engineering
Account type
API
Share
Deployments API response with a weekly cron schedule and its next three run times

A scheduled deployment runs a Claude Managed Agents agent on a cron schedule. Each time it fires, the agent starts a new session and completes its task, so there is no scheduler for you to build or host.

Use it for recurring work such as a nightly data sync, a weekly compliance scan, or a daily digest.

You can pause, resume, or archive a deployment at any time, or trigger extra runs on demand. Scheduled deployments are in public beta.

In the same release, vaults can hold environment variable credentials, so agents can use CLIs, SDKs, and other services that authenticate through environment variables.

Earlier updates

Jun 9, 2026
Jun 8, 2026
Jun 2, 2026
Jun 1, 2026
May 29, 2026
May 28, 2026
All updates