Check a Claude Managed Agents agent against our security guide with one command

Run /claude-api managed-agents-secure in Claude Code to compare a Claude Managed Agents agent's settings with Anthropic's published security guide.

Account type
API
Related links
Share
Claude Code terminal: the managed-agents-secure command and its report listing settings to change

Run /claude-api managed-agents-secure in Claude Code to compare a Claude Managed Agents agent's settings with Anthropic's published security guide. Before an agent goes to production, you get the check in one command, instead of reading the guide line by line against your configuration.

Earlier updates

Oct 19, 2026
Oct 15, 2026
Oct 14, 2026
All updates