BetaMay 19, 2026

Self-hosted sandboxes for tool execution in Claude Managed Agents

Claude Managed Agents can now run tools in a sandbox you control, in public beta, so tool execution runs in an environment you configure.

Account type
API
Share
Claude Console Environments page listing a cloud and a self-hosted environment

Claude Managed Agents can now run tools in a sandbox you control instead of on our infrastructure, so tool execution and the files it uses run in an environment you configure, while the agent loop stays on Anthropic's infrastructure.

Run the sandbox on your own infrastructure, or let a managed provider such as Cloudflare, Daytona, Modal, or Vercel handle compute and isolation. It's in public beta, and you create one from the Environments page in the Claude Console.

Earlier updates

May 13, 2026
May 12, 2026
May 11, 2026
May 7, 2026
All updates