Aug 7, 2026

Set spend limits on your sessions in Claude Managed Agents

Set a budget on a session, a hard cap on spend at list rates; a session that reaches it pauses instead of starting new model requests.

Department
Engineering
Account type
API
Share
Python code creating a Managed Agents session with a budget, and its budget_reached event

You can now leave a Claude Managed Agents session running without an open-ended bill. Set a budget, a hard cap on spend at list rates, and a session that reaches it pauses with the budget_reached stop reason instead of starting new model requests.

A session can also have an advisor, a model at least as capable as the agent's own that the primary thread consults mid-turn, at moments like planning or a final review. Consultations bill at the advisor's rates.

Choose where inference runs with inference_geo, per agent or per session, and any skills in a mounted repository's .claude/skills folder are discovered at session start.

Earlier updates

Aug 6, 2026
Aug 5, 2026
Aug 3, 2026
Jul 28, 2026
Jul 24, 2026
All updates