Aug 19, 2026

Choose which websites a Claude Managed Agents agent can read

Set allowed or blocked domains on an agent's web search and web fetch tools.

Account type
API
Share
Managed Agents code: allowed_domains on web_search, blocked_domains on web_fetch

You can now decide what a Claude Managed Agents agent reads on the web, by setting allowed_domains or blocked_domains on its web_search and web_fetch tools. Sessions in a self-hosted sandbox can attach memory stores too; the Python, TypeScript, and Go workers download each store into the sandbox and sync changes back.

To see where a session's time and money went, the Console session viewer has a timeline minimap, a transcript grouped by model request, and an Inspector panel for cost, raw events, per-tool statistics, and per-thread activity.

Earlier updates

Aug 19, 2026
Aug 18, 2026
Aug 13, 2026
Aug 12, 2026
All updates