Nov 4, 2026

Claude Marketplace adds agents and products for security, creative, and productivity work

There are now over 25 partner agents and products, and eligible enterprise customers can apply committed spend toward them.

Product
Claude
Feature
Plugins
Account type
EnterpriseAPI
Share
Claude Marketplace grid with new Security and Creative partner listings and more below

Claude Marketplace, where teams find partner tools and services to get more from Claude, has new additions across security, developer infrastructure, creative, and productivity. There are now over 25 partner agents and products.

New listings include Chainguard, Checkmarx, Cyera, Rubrik, and Tanium for security, Datadog and Netlify for development infrastructure, AirOps, Runway, and Webflow for marketing and creative work, and Asana, Glean, monday, and Zoom for productivity.

Eligible enterprise customers can apply a portion of their committed Anthropic spend toward these solutions.

Earlier updates

Nov 3, 2026

Plugins auto-connect at Claude login

In beta, plugins an admin sets up now connect automatically on eligible plans when members with a matching email log in to Claude, if the plugin's MCP server accepts Claude as a trusted issuer, with no sign-in page or re-authorizing.

Nov 2, 2026
Oct 30, 2026
All updates