Jul 28, 2026

MCP's fifth spec release lets servers run on serverless and edge infrastructure

The fifth MCP spec release brings a stateless core, a versioned extensions framework, and hardened authorization.

Feature
Plugins
Department
Engineering
Related links
Share

The fifth spec release of the Model Context Protocol is now live:

  • Stateless core. MCP moves from a bidirectional stateful protocol to a request/response model, so servers can deploy on serverless and edge infrastructure.
  • Standardized extensions. MCP Apps and Tasks now ship under a versioned extensions framework, a formal path to add things like interactive UIs and long-running work without changing the core protocol.
  • Hardened authorization. Authorization now aligns with production OAuth 2.0 and OIDC deployments, so servers connect to enterprise identity systems such as Entra or Okta without workarounds.

Support is rolling out across Claude products.

Earlier updates

Jul 24, 2026
Jul 23, 2026
Jul 22, 2026
All updates