MCP elicitation is now generally available

MCP servers can pause a call to ask you for input with a form or a link, now generally available on Pro, Max, and Ultra plans.

Feature
Plugins
Department
Engineering
Related links
Share
Claude Code terminal: an MCP server requests input, a filled form with Accept and Decline

With elicitation, a Model Context Protocol (MCP) server can stop partway through a call to show you a form or send you a link, then pick up where it left off. That lets you sign off on steps like a payment or deleting data.

Elicitation is generally available in Claude and Claude Code on Pro, Max, and Ultra plans and is rolling out to Team and Enterprise organizations, with servers that support it. In the Claude Code terminal, requests appear on their own when a server sends them, and the elicitation request docs cover how to answer them.

Earlier updates

Nov 24, 2026
Nov 23, 2026
Nov 20, 2026
All updates