BetaDec 15, 2026

MCP events are now in beta in Claude Code

We’re testing a way for Claude Code to react to events from MCP servers, and we’d like your feedback.

Feature
Plugins
Department
Engineering
Account type
Individual
Related links
Share

Claude Code can now subscribe to events from Model Context Protocol (MCP) servers that offer them. When an event arrives, like a build finishing, Claude can act on it.

This is an opt-in beta on Pro, Max, and Ultra plans. To try it, start Claude Code v2.1.345 or later in a local terminal with the environment variable CLAUDE_CODE_EXPERIMENTAL_MCP_EVENTS=1.

The beta may change as we learn from your feedback. If something breaks or could work better, open an issue on GitHub.

Earlier updates

Dec 14, 2026
Dec 13, 2026
Dec 12, 2026
All updates