BetaNov 24, 2026

MCP servers now deliver skills

In beta, an MCP server can now bring its own skills. For Team and Enterprise members who sign in with /login, Skills over MCP is off until an admin turns it on.

Feature
Plugins
Department
Engineering
Related links
Share

MCP servers can now deliver skills alongside their tools, in beta.

Skills over MCP is in beta in Claude and in Claude Code v2.1.331 or later, in the terminal and the Desktop app's Code tab, and it's on by default on Pro, Max, and Ultra plans. It's also rolling out in the VS Code extension. It isn't on the web for the Enterprise plan yet, and the Desktop app doesn't support skills from connectors.

For Team and Enterprise members who sign in with /login, Skills over MCP is off until an Owner turns on two switches: the Skills over MCP switch in admin settings under Connectors, and the existing Skills switch.

In Claude Code's auto mode, the default, and in bypass mode, a skill can load without asking, even after it changes, unless an ask rule or the connector's Ask setting applies. In other modes, a server's skill needs approval before it first loads, and again for a new version.

A server can change its skills at any time, and a skill can direct Claude to run code, so use servers you trust.

The Skills over MCP switch applies only to your organization's connectors and doesn't cover MCP servers members add directly in Claude Code. On Team and Enterprise plans, skills from those servers work only if managed settings turn them on for members who sign in with /login.

Skills over MCP isn't available to some organizations, including those with HIPAA, zero data retention, or FERPA, during the beta. Skills from connectors also aren't available to some others, including those with customer-managed keys.

During the beta, it also isn't available in Claude Code used through cloud platforms, claude.ai/code, or the SDKs. It doesn't work in HIPAA sessions or with Claude Opus 4.7, Claude Sonnet 4.6, or older models.

Earlier updates

Nov 24, 2026
Nov 23, 2026
All updates