BetaDec 9, 2026

MCP Tasks is now available in beta on Claude Managed Agents

In beta, an MCP server can now run a long call as an MCP Task for up to 24 hours while your agent keeps working.

Department
Engineering
Related links
Share
Console's Managed Agents Sessions list: two sessions, one running, IDs grayed

In Claude Managed Agents, an MCP server can now run a call as an MCP Task, a background job that runs for up to 24 hours while your agent keeps working and replying to your messages.

To start, turn on async tools when you create a session by setting async_tools to {"type": "enabled"}. When an MCP Task finishes, its result goes back to your agent.

MCP Tasks is in beta on the Claude API, Claude Platform on AWS, and Claude Models on Google Cloud (Anthropic managed) for eligible models, and it works with MCP servers that support the MCP Tasks extension and protocol version 2026-07-28.

You're billed for session runtime for as long as an MCP Task runs.

Earlier updates

Dec 9, 2026
Dec 8, 2026
All updates