BetaDec 18, 2026

Claude can now see images returned through the MCP connector

In beta on the Messages API, Claude now gets the actual image when a tool on a remote MCP server returns one, instead of a line of text.

Department
Engineering
Account type
API
Related links
Share
Diagram of a chart image from a remote MCP server passing through the MCP connector to Claude

When a tool on a remote Model Context Protocol (MCP) server returns an image in its result, the MCP connector now passes that image to Claude. Before, Claude couldn't see the image and got only a line of text saying the tool had returned an image.

The change is in beta for developers who connect to remote MCP servers directly from the Messages API. To turn it on, send mcp-client-2026-11-21 as your only MCP beta header.

Earlier updates

Dec 18, 2026
Dec 17, 2026
All updates