MCP tunnels are now generally available on Claude Enterprise

Connect Claude to MCP servers inside your private network with MCP tunnels, now generally available on Claude Enterprise.

Product
Claude
Account type
Enterprise
Share
Diagram of Claude beside a private network where one tunnel links out to several MCP servers

MCP tunnels are now generally available on Claude Enterprise, so you can connect Claude to MCP servers inside your private network without opening inbound firewall ports.

To get access, contact your Anthropic account team.

Your infrastructure team runs the tunnel software inside your network. Members then use those servers as custom connectors.

Tunnels are not available for HIPAA-ready organizations. Research preview tunnels keep working but do not move over automatically.

Read the MCP tunnels docs to get started.

Earlier updates

Dec 16, 2026
Dec 15, 2026
All updates