BetaMay 19, 2026

MCP tunnels are now available as a research preview

A research preview lets you connect Claude to MCP servers that live inside your private network.

Account type
API
Related links
Share
Claude Console MCP tunnel page with its domain, MCP tunnels selected under Manage

MCP tunnels are now available as a research preview. They connect Claude to MCP servers inside your private network without opening inbound ports or exposing services to the public internet, so agents can reach internal systems while those services stay within your enterprise boundary.

Organization admins manage tunnels in the Claude Console, and you need to request access.

Earlier updates

May 19, 2026
May 13, 2026
May 12, 2026
May 11, 2026
All updates