Memory now works across chat and Cowork, and you decide what is in it

Memory now works across chat and Cowork in the cloud.

Product
Claude
Feature
Memory
Share
Claude sidebar with its Chat and Cowork tab beside Settings open on Memory habits

What Claude remembers in chat now comes with you into Cowork, so you don't have to re-explain yourself when you move from a conversation to a task.

Everything Claude remembers is listed under Topics in Settings > Your Claude, where you can edit or delete any item. Topics such as health or beliefs stay out unless you turn on Include sensitive topics in memory.

Memory is on by default for Free, Pro, Max, and Ultra. On Team and Enterprise, admins control availability in Organization settings, and memory is off for individual users until they turn it on.

Earlier updates

Aug 24, 2026
Aug 21, 2026
Aug 20, 2026
Aug 19, 2026
All updates