Claude's memory is now a set of entries, not a daily summary

Claude now keeps what it remembers as separate entries, sorted by category, and updates them as you talk.

Product
Claude
Feature
Memory
Share
Claude Settings dialog with Memory selected, entries filed under Habits and People

Claude's memory is now a set of separate entries, each filed under a category, instead of one summary written once a day. Claude reads and updates them while you talk, so what you say can carry into your next conversation right away.

You can review, edit, or turn off memory in Settings > Your Claude.

Earlier updates

Jul 9, 2026
Jul 8, 2026
Jul 7, 2026
Jul 2, 2026
Jul 1, 2026
Jun 30, 2026
All updates