BetaNov 2, 2026

Message threads send only new messages each turn

Long conversations and agent loops send smaller requests and get a lower time to first token. In public beta.

Department
Engineering
Account type
API
Share

With message threads, the first request now includes the full conversation and starts a thread, and each one after that sends just the new messages and the ID of the previous response.

Message threads are on by default for most Claude Code users, and in Claude Code, requests with 500K to 1M tokens see median time to first token drop by about 35%. To use them in your own requests, add the thread parameter and the message-threads-2026-08-12 beta header.

A thread expires 5 minutes after its last request and is deleted within 1 hour of its last use. Message threads are in public beta on the Claude API, Claude Platform on AWS, Claude Models on Google Cloud (Anthropic managed), and Claude in Microsoft Foundry.

Earlier updates

Oct 30, 2026
Oct 29, 2026
Oct 28, 2026
All updates