Messages API requests can now be up to 128 MB

The limit for the Messages API and Token Counting API rose from 32 MB on the native Claude API.

Department
Engineering
Account type
API
Related links
Share

Requests to the Messages API and the Token Counting API can now be up to 128 MB on the native Claude API, up from 32 MB. Long agent conversations and requests with many images or documents are less likely to need trimming first. Past the limit you get a 413 request_too_large error.

Other platforms keep their original limits, from 20 MB on Amazon Bedrock to 32 MB on Microsoft Foundry.

Earlier updates

Oct 27, 2026
Oct 26, 2026
Oct 23, 2026
All updates