The Microsoft 365 connector can now write, not just search

Claude can now send email, manage calendar events, and update files in OneDrive and SharePoint, with write tools turned on.

Product
Claude
Feature
Plugins
Account type
TeamEnterprise
Share
Microsoft 365 connector settings listing Write/delete tools, including outlook_send_mail

The Microsoft 365 connector can now write, not just read and search. Turn on write tools and Claude can also act: draft, send, and organize email, manage events on your calendar, change mailbox settings, and create or update files in OneDrive and SharePoint. Reading and searching are unchanged, and Teams is still read-only.

Write tools need two approvals before members can use them. A Microsoft Entra administrator consents to the updated permission set, and an admin turns the tools on for your organization.

Earlier updates

Jul 7, 2026
Jul 2, 2026
Jul 1, 2026
Jun 30, 2026
Jun 29, 2026
All updates