Connect a personal Microsoft account to Claude

Outlook.com, Hotmail, Live, and MSN accounts connect Outlook and OneDrive on Free, Pro, Max, and Ultra, with no admin.

Product
Claude
Feature
Plugins
Account type
Individual
Share
Connect Microsoft 365 dialog with Personal account selected over Work or school account

You can now connect your own Outlook.com, Hotmail, Live, or MSN account to Claude and have it search your mail and files, draft and send email, manage your calendar, and create or update files in OneDrive. This works on Free, Pro, Max, and Ultra plans and needs no admin.

On the web, add the Microsoft 365 connector in Connectors and choose Personal account. After that, the connector works in Claude for iOS and Android too. A personal account doesn't currently include SharePoint, Teams, shared mailboxes, or inbox rules, and Team and Enterprise plans aren't shown the option.

Earlier updates

Nov 2, 2026
Oct 30, 2026
Oct 29, 2026
All updates