Microsoft 365 connector write tools turning on by default

Starting December 9, off-by-default Microsoft 365 write tools will gradually turn on with Always ask where the connector was first added before November 9.

Product
Claude
Department
IT and admins
Account type
TeamEnterprise
Share

Starting December 9, write tools that are off by default, and that no admin has blocked, will gradually turn on with Always ask for eligible Team and Enterprise organizations that first added the Microsoft 365 connector before November 9.

Saved settings are kept, so a blocked tool or connector stays Blocked. If a tool is set to Always allow, Claude may use it without asking anyone first, including in “Automatically approve” mode and in some scheduled tasks.

You can review write tools in Connectors and block any you want off. Saving applies at once: unblocked tools turn on, and members' earlier Always allow choices can take effect, so Claude may stop asking. See the Help Center for more details.

Earlier updates

Dec 9, 2026
Dec 8, 2026
Dec 7, 2026
Dec 4, 2026
All updates