BetaSep 1, 2026

Change effort and instructions partway through a long conversation

Three betas for long conversations: per-message effort, turn-scoped system messages, and progress notes from thinking.

Department
Engineering
Account type
API
Related links
Share

Three betas now give long conversations more control:

  • Add a system message with output_config.effort inside messages to change effort for later turns while preserving the prompt cache.
  • Set clear_at to next_user_message and a system message renders for the current turn only, then stays in history at no token cost.
  • Set thinking.display to updates to get the short progress notes Claude writes between tool calls, so your users have something to read while an agent works.

The headers are mid-conversation-output-config-2026-07-01, mid-conversation-system-clear-at-2026-08-21, and thinking-display-updates-2026-08-18. Per-message effort works on Claude Fable 5.1, Claude Mythos 5.1, and Claude Opus 5 on the Claude API.

Earlier updates

Sep 1, 2026
Aug 28, 2026
Aug 27, 2026
Aug 26, 2026
All updates