Change instructions mid-conversation and keep your cache

Send system messages after a user turn, so instructions can change in a long session without losing cache hits.

Department
Engineering
Account type
API
Related links
Share

Instructions sometimes change partway through a long session. You can send a role: "system" message inside the messages array, after a user turn, and keep your prompt cache hits, so an agent gets new instructions without paying to reprocess the conversation.

Placement rules apply. It's on Claude Opus 4.8, on the Claude API, Claude in Amazon Bedrock, and Google Cloud.

Earlier updates

May 28, 2026
May 27, 2026
May 21, 2026
May 19, 2026
All updates