BetaJul 24, 2026

Add or remove tools mid-conversation and keep your cache

A new beta lets you change a conversation's tool list from one turn to the next without losing the prompt cache.

Department
Engineering
Account type
API
Related links
Share

A conversation's tool list no longer has to stay fixed. You can add or remove tools from one turn to the next and the prompt cache stays intact, so an agent can pick up a tool when a task needs it and keep the savings.

It's in beta on Claude Fable 5, Claude Mythos 5, Claude Opus 5, and Claude Opus 4.8. Send the mid-conversation-tool-changes-2026-07-01 header with your requests.

Earlier updates

Jul 24, 2026
Jul 23, 2026
Jul 22, 2026
Jul 21, 2026
Jul 16, 2026
All updates