Dec 9, 2026

Mobile restrictions cover browsers, notifications, and calls

The mobile access setting for Team and Enterprise plans now also covers claude.ai in mobile browsers, push notifications, and Claude Duet voice calls.

Product
Claude
Surface
Mobile
Department
IT and admins
Share

The setting that controls access to your organization from the Claude mobile apps now also covers claude.ai in phone and tablet browsers, push notifications to the mobile apps, and Claude Duet voice calls.

There's no new setting, and anyone you've already blocked from the Claude mobile apps is now covered too, with no action needed. The setting is still under Organization settings > Capabilities > Claude mobile apps. The Help Center lists current limitations.

Earlier updates

Dec 8, 2026
All updates