BetaJul 1, 2026

Enterprise admins can now control model access for their team

Model entitlements, in beta, control which models and effort levels are available. Admins can also set a default.

Department
IT and admins
Account type
Enterprise
Share
A role's model access table: Opus 4.8 capped at Medium, Sonnet 5's effort menu open on High

Admins on Enterprise plans can now control which models their users have access to and which effort levels they can use, for specific roles or for the whole organization. You can do this from the model settings page in Admin settings. Model entitlements are in beta.

You can also set the model that new conversations start with across chat, Cowork, and Claude Code, so routine work doesn't default to the most expensive option. In Claude Code, that choice shows up as Org default or Role default in /model for anyone who hasn't picked a model themselves.

Earlier updates

Jun 30, 2026
Jun 29, 2026
Jun 26, 2026
Jun 25, 2026
Jun 23, 2026
All updates