BetaAug 27, 2026

The Model Hardware Standard is now available as a research preview

A shared specification for AI agents to safely operate lab and manufacturing devices. Access is by application.

Department
Engineering
Related links
Share

The Model Hardware Standard (MHS) is now available as a research preview, a shared specification for AI agents to safely operate physical devices.

It lets agents run several lab and manufacturing instruments in parallel, such as microscopes, liquid handlers, and robotic arms, and cuts integration work that usually takes weeks or months to hours or minutes.

The research preview is open to a first group of scientific research labs and advanced manufacturers. You can apply for access. Claude's spatial and physical reasoning has limits that still require expert oversight.

Earlier updates

Aug 26, 2026
Aug 25, 2026
Aug 24, 2026
All updates