Oct 7, 2026

Monthly API credits now come with Max, Ultra, and Team plans

Use the credits to run your own apps and agents on the Claude Platform. Claim them by linking a Console organization.

Share
Claude Billing settings with the new API credits section under the Max plan

Max, Ultra, and Team plans include monthly credits for the Claude Platform, so you can now run apps and agents of your own without adding a payment method.

  • Max gets $100 in credit a month.
  • Ultra gets $200 a month.
  • Team gets $20 per Standard seat and $100 per Premium seat, pooled and capped at $500 a month.

Claim them by linking a Claude Console organization: on Max or Ultra in Settings > Billing, and on Team in Organization settings > Billing. The credits reach accounts over a few days.

Earlier updates

Oct 7, 2026
Oct 6, 2026
Oct 5, 2026
Oct 1, 2026
All updates