BetaJul 9, 2026

See a monthly recap of how you use Claude

Reflect shows your topics, busiest day, and working patterns, and you can now set break reminders and quiet hours.

Product
Claude
Account type
Individual
Share
A monthly recap of how you use Claude

Once a month, Settings > Wellbeing > Reflect now gives you a recap of your time with Claude. It covers which topics took your time, the day and the hour you were most active, and a few observations about the way you work with Claude.

The recap is in beta for Free, Pro, Max, and Ultra plans, on the web and in Claude Desktop, with memory on. You can also set optional break reminders and quiet hours.

Earlier updates

Jul 8, 2026
Jul 7, 2026
Jul 2, 2026
Jul 1, 2026
Jun 30, 2026
All updates