Monthly recap is now available on mobile

Your monthly recap of how you work with Claude is now generally available, including in the iPhone and Android apps.

Product
Claude
Surface
Mobile
Account type
Individual
Share
A phone showing Claude's monthly recap: a headline for the month, most active day, peak hour

You can now open your monthly recap in the iPhone and Android apps, as well as on the web. It shows how you work with Claude each month.

The recap is available on Free, Pro, Max, and Ultra plans with memory turned on, and not on Team or Enterprise plans. It's rolling out, so it may not be on every account yet. On the web, in the new Settings layout, find it in Settings > Wellbeing > Reflect.

Work that runs only on your own computer, such as local Claude Code sessions, isn't included in the recap. Some conversations are left out, including incognito chats and those that used a health integration or your linked accounts in Personal Finance.

Earlier updates

Nov 23, 2026
Nov 20, 2026
All updates