BetaDec 17, 2026

More voice and dictation languages

Voice mode and dictation now work in more languages, in beta on all plans.

Product
Claude
Feature
Voice
Share

Voice mode and dictation now work in more languages, so you can talk with Claude or speak your prompts in more of the languages you use.

Voice mode and dictation in languages other than English are in beta on all plans, including Free, Pro, Max, Ultra, Team, and Enterprise. Voice mode works on Claude for iOS and Android, Claude Desktop, and the web, and dictation works in Claude for iOS and Android.

To pick your voice mode language on the web or Claude Desktop, go to Settings > Capabilities > Voice > Spoken language (or Settings > General > Voice > Language). In Claude for iOS or Android, go to Settings > Voice and dictation, then Language under Voice mode or Dictation.

Earlier updates

Dec 16, 2026
All updates