BetaDec 14, 2026

Move chats into projects

You can now move your own chats into your private projects, in beta on Pro, Max, and Ultra plans.

Product
Claude
Feature
Projects
Account type
Individual
Share

Earlier updates

Dec 14, 2026
Dec 13, 2026
Dec 12, 2026
Dec 11, 2026
All updates