Dec 10, 2026

Organization settings has a new menu

On Team and Enterprise plans, the Organization settings menu now has collapsible sections, with search and a notifications bell at the top of the page.

Product
Claude
Account type
TeamEnterprise
Share

The Organization settings menu now groups pages into collapsible sections, and search and a notifications bell are at the top of the page.

Billing and Usage now sit in a new Spend section, and History is now Billing history. Back to app moves to the bottom of the menu, and personal settings are in the profile menu. Your settings, permissions, and links stay the same.

The new menu is rolling out on Team and Enterprise plans. Enterprise organizations with Home keep using Home for notifications.

Earlier updates

Dec 10, 2026
Dec 9, 2026
All updates