Claude for Nonprofits adds a plugin for fundraising, marketing, and hiring

A set of skills and connectors built with about 30 nonprofits, installed automatically for nonprofits on Team and Enterprise at no added cost.

Product
Claude
Feature
Plugins
Department
Marketing
Account type
TeamEnterprise
Share
Claude for Nonprofits selected in the plugin list, beside a chat drafting fundraising work

The new Claude for Nonprofits plugin is a set of skills and connectors built with about 30 nonprofits. It helps teams set up Claude with their organization's context and policies, supports fundraising from finding funders through proposals and reports, and takes on work in marketing, hiring, and board support.

Start by asking Claude to map where your organization keeps its information, since the other skills build on that map.

The plugin is installed automatically for nonprofits on Team and Enterprise plans, at no additional cost.

Earlier updates

Oct 23, 2026
Oct 22, 2026
Oct 21, 2026
All updates