BetaOct 14, 2026

Trace API requests and agent sessions with OpenTelemetry

OpenTelemetry export, in beta, sends spans for Messages API requests and Claude Managed Agents sessions to your own tools.

Department
Engineering
Account type
API
Share
Claude Console OpenTelemetry page with a Healthy trace destination and Add destination button

You can now follow Messages API requests and Claude Managed Agents sessions in your own observability platform, next to the rest of your systems. OpenTelemetry export is in beta and sends traces to any platform that accepts OTLP.

Spans come from two places. The Claude SDK emits them in Python, TypeScript, C#, Go, Java, PHP, and Ruby. For spans from the API itself, add an OpenTelemetry destination in the Claude Console.

Earlier updates

Oct 9, 2026
Oct 8, 2026
Oct 7, 2026
All updates