OpenTelemetry tracing is now generally available on the Claude Platform, including Claude Platform on AWS and Claude Models on Google Cloud (Anthropic managed). You can now trace Message Batches API requests, follow tool use into your MCP servers, and track token usage and errors by end user. It works with any OpenTelemetry-compatible tool, with setup guides from our partners.
OpenTelemetry for the Claude Platform is generally available
OpenTelemetry for the Claude Platform is now generally available, so you can trace Claude requests in the observability platform you already use.
Earlier updates
Rust SDK for the Claude API is now available
The Rust SDK for the Claude API is now available in public beta, so you can build with Claude in Rust using typed requests and responses.
Claude for PowerPoint now builds slides in parallel
Claude for PowerPoint now builds several slides at once, so you can get a full deck back sooner.
Security center now covers Claude for Microsoft 365
Claude Enterprise admins can now review the security controls for Claude in Excel, Word, PowerPoint, and Outlook in the security center.
MCP tunnels are now generally available on Claude Enterprise
Connect Claude to MCP servers inside your private network with MCP tunnels, now generally available on Claude Enterprise.
Claude for Word now lists its redlines in one place
Claude for Word now lists its edits to a counterparty's markup as tracked changes in one place, so you can accept or reject each one.
You can now send and save files with managed MCP servers
In Claude Desktop on third-party (3P), you can now send files to the HTTP servers among your managed Model Context Protocol (MCP) servers and save the files they return.
Design and Slides are now generally available in Claude Desktop on 3P
Design and Slides, for making designs and slide decks with Claude, are now generally available in Claude Desktop on third-party (3P).
Voice conversations in Claude Code
You can now have a voice conversation with Claude in Claude Code on web and desktop, in beta on Pro, Max, Ultra, and Team plans.
