Oct 8, 2026

OSS Scanner is now available for open-source projects

OSS Scanner is an opt-in service that scans eligible open-source projects with our strongest models, at no cost.

Share

OSS Scanner, a new opt-in service for open-source maintainers, is now available. Projects that join are scanned regularly and in depth by our strongest models, Claude Mythos among them, and pay nothing.

Each report brings a self-contained reproducer, an explanation of the vulnerability, and, when there is one, a candidate patch. Reports come straight from the model, with no human review or triage. That makes scans faster and more frequent, and it means a report can be wrong.

Core maintainers of eligible projects enroll with a pull request to the OSS Scanner repository on GitHub. Eligibility is decided case by case, for projects with a critical impact on infrastructure and user security.

Earlier updates

Oct 8, 2026
Oct 7, 2026
Oct 6, 2026
All updates