BetaNov 5, 2026

Personal Finance in Claude is now available in beta

Connect your bank and card accounts and ask about your money in your own words. Read-only, on Pro, Max, and Ultra in the US.

Product
Claude
Account type
Individual
Related links
Share
Three phones showing Personal Finance in Claude: top merchants, cash flow, and spending this month

Personal Finance in Claude is now available in beta, letting you connect your bank and card accounts and ask about your money in your own words. Claude answers from your balances and transactions, in everyday language, and can explain any term that's new to you.

It can add up spending across accounts, point to charges that hit twice or a bill that has crept up, and build a spending chart or a calendar of what's due.

Access is read-only, so Personal Finance can't move, manage, or invest your money. You connect an account by signing in to your bank yourself, and Claude doesn't ask for or see your bank password. You can unlink an account at any time.

It starts rolling out in beta this week on the Pro, Max, and Ultra plans in the US. When you see Personal Finance in the sidebar, open it and connect one account.

Earlier updates

Nov 4, 2026
Nov 3, 2026

Plugins auto-connect at Claude login

In beta, plugins an admin sets up now connect automatically on eligible plans when members with a matching email log in to Claude, if the plugin's MCP server accepts Claude as a trusted issuer, with no sign-in page or re-authorizing.

Nov 2, 2026
Oct 30, 2026
All updates