BetaDec 18, 2026

Privacy mode for Personal Finance is now available

You can now open Personal Finance, in beta, without showing your balances to everyone nearby.

Product
Claude
Account type
Individual
Related links
Share
A Personal Finance screen in beta with its widgets hidden behind a privacy banner

Privacy mode now hides your balances in Personal Finance, though your chats aren't hidden.

On the web or desktop, go to Personal Finance > 3 dots menu > Turn on privacy mode. On iPhone or Android, turn it on in Personal Finance > Settings > Privacy mode, and while it's on, you can show your balances again by unlocking with Face ID or your passcode on iPhone, or your fingerprint or passcode on Android.

Privacy mode is part of Personal Finance, which is in beta on the Pro, Max, and Ultra plans in the US. Privacy mode works on the web, desktop, Android 13 or later, and iPhone with the latest version of the app.

Earlier updates

Dec 18, 2026
All updates