Plugins API is now generally available

Claude Enterprise admins can now manage their organization's plugins from their own tools and release pipelines with the generally available Plugins API.

Product
Claude
Department
IT and admins
Share

The Plugins API is now generally available, so you can manage your organization's plugins from your own tools. You can list the plugins in your organization, publish new plugins and versions, choose which version members get, and set who can use each plugin.

You can also download a version's files to review them, and check a Git marketplace's contents before you connect it.

To get started, have your primary owner create an Enterprise Admin API key in Organization settings > API, with read:plugins to view plugins and write:plugins to publish, set versions, or change access.

For example, your release pipeline can upload a new version of a plugin and, if something breaks, switch members back to the version they had before.

The Plugins API is available to eligible Claude Enterprise organizations.

Earlier updates

Dec 14, 2026
Dec 13, 2026
Dec 12, 2026
Dec 11, 2026
All updates