BetaNov 3, 2026

Plugins auto-connect at Claude login

In beta, plugins an admin sets up now connect automatically on eligible plans when members with a matching email log in to Claude, if the plugin's MCP server accepts Claude as a trusted issuer, with no sign-in page or re-authorizing.

Product
Claude
Department
IT and admins
Account type
TeamEnterprise
Share

Admins on eligible Team and Enterprise plans can now set up a plugin once, even without an identity provider, and members with a matching email connect automatically when they log in to Claude. Auto-connect is in beta and works with connectors whose provider supports it.

When Claude connects a member, it checks organization membership, not SSO, MFA, or the app's own sign-in rules, and matches members by email. When someone leaves, Claude stops signing them in, but access a service already granted lasts until it expires, so remove them from that service too, before their email address is reused.

To start, open a connector in Organization settings > Connectors, choose Set up next to Managed authorization, and pick Claude-issued, then have someone who runs the connected app add your issuer URL as a trusted issuer. If you're building plugins, you can add support.

Earlier updates

Nov 3, 2026
Nov 2, 2026
Oct 30, 2026
All updates