
You can now install and use plugins in chat. Type / or click + to see their skills, though hooks and subagents still run in Cowork and appear grayed out in chat.
Plugins in chat are generally available on Pro, Max, Team, and Enterprise plans.
Plugins now appear in chat on the web and in the Chat tab of Claude Desktop.

You can now install and use plugins in chat. Type / or click + to see their skills, though hooks and subagents still run in Cowork and appear grayed out in chat.
Plugins in chat are generally available on Pro, Max, Team, and Enterprise plans.
Send system messages after a user turn, so instructions can change in a long session without losing cache hits.
A refusal response returns a category and an explanation, so your app can route each kind.
Enterprise admins can decide which connectors, and which tools on each connector, every custom role can use.
Claude Opus 4.8 runs at 2.5x speed in fast mode, at a third of what fast mode cost on earlier models.
Claude writes its own orchestration script, fans a big job out to parallel subagents, and checks the work first.
Claude Opus 4.8 improves on Opus 4.7 in coding, agentic work, reasoning, and knowledge work, at the same price.
Messages API responses now break thinking tokens out of the output tokens you are billed for.
New Compliance API integrations let IT and security teams govern Claude like the rest of their stack.