Plugins, skills, and connectors move to one Plugins page

One Plugins page now replaces the separate Skills, Connectors, and Plugins tabs on Free, Pro, Max, and Ultra plans.

Product
Claude
Feature
Plugins
Share
Claude sidebar with Plugins selected, beside the Plugins page with filters and your plugins

One Plugins page now replaces the separate Skills, Connectors, and Plugins tabs, and Customize in the sidebar becomes Plugins. Your own plugins come first, quick filters narrow the list to skills or connectors, and public plugins are labeled Verified or Community. What you've already installed stays installed.

The page is available on Free, Pro, Max, and Ultra plans.

Earlier updates

Nov 19, 2026
Nov 18, 2026
Nov 17, 2026
Nov 16, 2026
Nov 13, 2026
All updates