Dec 7, 2026

The Plugins page is now available on Enterprise plans

Enterprise plans now get one Plugins page for everything you add to Claude, with your own plugins listed first.

Product
Claude
Account type
Enterprise
Related links
Share

Enterprise members now find skills and connectors as plugins on one Plugins page, which takes the place of Customize in the sidebar.

The page is rolling out to Enterprise plans in the web and desktop apps, and it's on by default. See how the Plugins page works for more details.

Since November 30, for Enterprise organizations with the Plugins and skills switch off, synced plugins are blocked in Cowork and the Code tab in Claude Desktop, as they already were in chat. This switch was called Skills before, so it covers organizations that turned Skills off earlier.

Owners get plugins back in Claude Desktop by turning on Plugins and skills along with Cloud code execution and file creation.

Earlier updates

Dec 7, 2026
Dec 4, 2026
Dec 3, 2026
Dec 2, 2026
Dec 1, 2026
All updates