Plugins page starts rolling out to Team plans

The Plugins page, one place to find, add, and manage what you add to Claude, is now rolling out to Team plans, with Enterprise plans to follow.

Product
Claude
Feature
Plugins
Department
IT and admins
Account type
TeamEnterprise
Related links
Share
The Plugins page in Claude with search, Add, and tabs for all, connectors, skills, and other

Team plans are starting to get one page to find, add, and manage skills, connectors, and plugins, on the web and in the desktop app. Enterprise plans follow in the coming weeks.

On both plans, if Skills are off for your organization, plugins are now blocked in the desktop app too, including Cowork and the Code tab. To keep them working, an owner turns on Skills in Organization settings. The Help Center article has the steps.

Earlier updates

Nov 30, 2026
Nov 24, 2026
All updates