A team can now share one monthly budget

Pooled budgets give a group one shared monthly amount, so heavy users are less likely to hit an individual limit early.

Product
Claude
Account type
Enterprise
Share
Spend limits dialog for a group, with a monthly pooled budget shared by the whole group

A pooled budget now gives a group one shared monthly amount, so people who use Claude heavily are less likely to hit an individual limit early in the month while others leave budget unspent.

Every request counts against both the member's own limit and the pool: a member stops when their own limit runs out, or when every pooled budget they can use is used up. Anyone who hits a limit can ask for more from inside Claude, and the request goes to admins.

Setup suggests an amount from the group's recent usage, and admins with billing permissions get email alerts at 50%, 75%, 95%, and 100% of a budget. Pooled budgets are on usage-based Enterprise plans and on Standard or Premium seat plans with usage credits enabled, where they apply only to usage credits.

Earlier updates

Oct 28, 2026
Oct 27, 2026
Oct 26, 2026
All updates