BetaNov 6, 2026

Project tags show Claude Enterprise spend by cost code

Tag projects with your charge codes or client-matter numbers and see most project spend grouped by tag. In beta.

Account type
Enterprise
Share
Spend by project grouped by cost_code, each cost code with its share of spend

Claude Enterprise can now report spend against the codes your finance team already uses, like a charge code or a client-matter number. An Owner creates a tag in Organization settings, anyone who can edit a project sets its value, and spend groups by tag under Usage > Spend by project.

Tags cover chat and Cowork in a project, plus Claude Code in the terminal or on desktop once you add your project ID to settings.json as attributionProject.

Some products aren't covered, including Claude Code on the web, Claude in Slack, Claude in Chrome, and the Claude API. Work outside a project and earlier spend aren't tagged, so set tags before the work starts.

Project tags are in beta and already on for eligible organizations. Some organizations are currently left out, including those with a HIPAA configuration, customer-managed keys, zero or minimal data retention, or data stored outside the US.

Earlier updates

Nov 5, 2026
Nov 4, 2026
Nov 3, 2026
All updates