BetaDec 10, 2026

Admin API for project tags is now available

Claude Enterprise organizations can now set project tags from their own systems, in beta, so usage and cost reports group by the codes they already track.

Product
Claude
Department
IT and admins
Account type
Enterprise
Share
Code card of an Admin API response tagging a project with cost_code CC-4410, on warm gray

You can now manage project tags through the Admin API, so if you charge Claude spend back to cost centers or client-matter numbers, your own systems can tag claude.ai projects without anyone doing it by hand.

To start, an organization owner creates a tag key, a reporting category like cost code, in claude.ai. With the API, you can list tag keys, add values to a key, and set tags on a project, and your Claude Enterprise usage and cost reports then group by those tags.

The Admin API for project tags is in beta for eligible Claude Enterprise organizations.

Earlier updates

Dec 9, 2026
All updates