Project tags is now generally available

Project tags is now generally available for eligible Claude Enterprise organizations, so you can tag projects, chats, and sessions with codes your organization already uses and see most of their spend by tag.

Product
Claude
Account type
Enterprise
Share
Diagram of three projects tagged with cost codes adding up in a spend by tag panel

Project tags is now generally available, so you can tag projects, chats, and sessions with a code your organization already uses, like a charge code or client-matter number, and see most of their spend by tag in organization settings or through the API. Project tags is for eligible Claude Enterprise organizations.

Project tags is on automatically for eligible organizations, but nothing changes until an Owner selects Create tag in Organization settings > Organization > Tags. An Owner can also let people tag chats and sessions outside projects. Everyone in your organization can see tag names and values.

Earlier updates

Dec 17, 2026

Dictate with quick write

Quick write, now rolling out in beta, lets you dictate with Claude in other apps on macOS, Windows, and Linux (X11), and what you say is typed where your cursor is.

A dictation bar listening below an email draft, with typed words ending at a blue text cursor
All updates