BetaDec 22, 2026

Projects can now message each other

You can now let one project message your other projects, in beta on Pro, Max, and Ultra plans.

Feature
Projects
Account type
Individual
Related links
Share
Project chat where Website launch asks Newsletter a question and gets its answer back, on peach

If you run more than one project, you can now let one project message your other projects.

The first time a project messages another project, you're asked for permission, with Allow once and Always allow options. You can turn off messaging for a project in its settings.

Messaging between projects is in beta on Pro, Max, and Ultra plans in the Claude apps, and it may change during the beta.

Earlier updates

Dec 21, 2026
All updates