BetaDec 18, 2026

The self-hosted Agent Proxy for Claude Code is now available in beta

The self-hosted Agent Proxy for Claude Code is now in beta, and it lets sessions on your self-hosted runners use your internal APIs and tools without being given your services' credentials.

Account type
TeamEnterprise
Related links
Share
Diagram of a proxy in your network that adds your credentials and sends request checks and session data to Anthropic.

You can now run the self-hosted Agent Proxy, a Linux program, in your network between self-hosted Claude Code sessions and the services they call. It checks each request with Anthropic's servers and adds your credentials to allowed requests.

The proxy runs in your network, but some session data still reaches Anthropic, including request details that can contain cookies or API keys. See what the proxy sends. Without network rules that limit your runners to the proxy, sessions can connect to other hosts directly.

The proxy is in beta for eligible Team and Enterprise organizations that run Claude Code on self-hosted runners, and it needs Claude Tag set up. To start, follow the setup docs.

Earlier updates

Dec 18, 2026
Dec 17, 2026
All updates