Publish skills and plugins to your organization's library

Members on the Team plan can now publish a skill or plugin they built to their organization's library, and the Enterprise plan follows on September 18.

Product
Claude
Department
IT and admins
Account type
TeamEnterprise
Share
Claude with Customize selected, on a skill page that says v1 is live for your organization

Members can now publish a skill or plugin they built to the organization's library, where everyone in the organization can find and use it, with no git required.

Owners choose in admin settings on claude.ai whether publishing is Open, Requires review, or Off, and new versions of a published skill or plugin go through the same setting. Under Requires review, requests go to one queue.

Publishing to the library is now generally available on the Team plan, where it's Open by default, and comes to the Enterprise plan on September 18.

Earlier updates

Sep 16, 2026
Sep 15, 2026
Sep 14, 2026
Sep 11, 2026
Sep 10, 2026
All updates