Python SDK 1.0

The SDK's HTTP layer moves from httpx to httpx2, a maintained, API-compatible fork.

Department
Engineering
Account type
API
Related links
Share

Python SDK 1.0 is a breaking release, so check before you upgrade.

It requires Python 3.10 or later, moves the HTTP layer from httpx to httpx2, a maintained, API-compatible fork, and removes long-deprecated surface: the legacy Text Completions API, the temperature, top_p, and top_k parameters on Messages methods, and the tool runner's client-side compaction_control.

If you rely on httpx-based tracing or mocking tools, such as OTel, Sentry, or respx, call httpx2.alias_httpx() at startup. Without it, those tools stop seeing SDK traffic, and you won't get an error to tell you.

On the async client, with_raw_response results need await response.parse(), and AnthropicBedrock raises an error when no AWS region is configured instead of defaulting to us-east-1. The migration guide has before-and-after snippets for every change.

Earlier updates

Aug 19, 2026
Aug 18, 2026
Aug 13, 2026
All updates