Record a skill in Claude Cowork

You can now record your screen in Claude Cowork while you do a task, and Claude turns the recording into a skill that repeats your steps.

Product
Claude
Feature
Plugins
Surface
Desktop
Account type
IndividualTeam
Related links
Share
Cowork sidebar beside the composer's + menu with Record a skill highlighted

You can now record your screen in Claude Cowork while you walk Claude through a task, and Claude turns the recording into a skill it can run again. You don't need to write a skill file or a prompt yourself.

If you talk while you record, Claude gets extra context on what you're doing and why. When it builds the skill from your recording, Claude works out which tools and integrations the skill uses.

You can make a new skill or update an existing one. To start, choose Record a skill in Claude for Mac, on Pro, Max, and Team plans.

Earlier updates

Jul 16, 2026
Jul 14, 2026
Jul 10, 2026
Jul 9, 2026
All updates