Refusal responses now say why

A refusal response returns a category and an explanation, so your app can route each kind.

Feature
Safeguards
Department
Engineering
Account type
API
Share

When Claude declines a request, the stop_details field on the response gives you a category (cyber, bio, or null) and a human-readable explanation, so your application can now send different kinds of refusal to the right next step instead of showing every user the same dead end.

Earlier updates

May 28, 2026
May 27, 2026
May 21, 2026
May 19, 2026
All updates