Request full Microsoft 365 files

In Claude apps that can save files, Claude can now ask for the full file from Microsoft 365, not just its text.

Product
Claude
Feature
Plugins
Related links
Share

In Claude apps that can save files, Claude can now ask the Microsoft 365 connector for the full file instead of only its extracted text. Claude works from a copy of the file saved in the session.

Rolling out on Pro, Max, and Ultra plans, and to eligible organizations on Team and Enterprise plans, through the Microsoft 365 connector.

Earlier updates

Dec 10, 2026
Dec 9, 2026
All updates