BetaDec 11, 2026

Give Claude tasks in voice mode

In voice mode, you can now ask Claude to make or update documents, presentations, and spreadsheets, and keep talking while it works.

Product
Claude
Feature
Voice
Account type
IndividualTeam
Related links
Share

In voice mode, you can now give Claude a task, like making a presentation, writing a document, or updating a spreadsheet, and keep talking while it works. Claude tells you about the results during the conversation, and you open the finished work in the same chat.

To start, start voice mode in a chat and say what you need. Giving Claude tasks in voice mode is in beta on Pro, Max, Ultra, and Team plans in Claude for iOS and Android, Claude Desktop, the web, and CarPlay. Tasks count toward your usage limits.

Earlier updates

Dec 11, 2026
Dec 10, 2026
All updates