Dec 8, 2026

Custom data retention now covers most Cowork scheduled task runs

Most Claude Cowork scheduled task runs now follow your chat retention period, or your retention period for all data if that's shorter.

Product
Claude
Department
IT and admins
Account type
Enterprise
Related links
Share
Data retention settings with separate periods on and chats kept Unlimited, on a lavender background

On Enterprise plans, custom data retention periods now cover most Claude Cowork scheduled task runs. Runs are deleted based on your chat retention period, or your retention period for all data if that's shorter. Owners and Primary Owners can set the chat retention period or the retention period for all data in Organization settings > Data and Privacy.

Covered runs are permanently deleted along with their transcripts and workspace files after their retention period ends, counted from each run's last activity.

See the Help Center for details on what's deleted.

Earlier updates

Dec 7, 2026
Dec 4, 2026
Dec 3, 2026
Dec 2, 2026
All updates