BetaDec 16, 2026

Rust SDK for the Claude API is now available

The Rust SDK for the Claude API is now available in public beta, so you can build with Claude in Rust using typed requests and responses.

Department
Engineering
Account type
API
Related links
Share

You can now build with the Claude API in Rust using the new Rust SDK, in public beta. To start, install it from crates.io with cargo add anthropic. Requests and responses are typed, and the SDK also supports streaming, structured outputs, retries, pagination, and tracing with OpenTelemetry.

The Rust SDK works with the Claude API, Amazon Bedrock, Claude Platform on AWS, Claude Models on Google Cloud (Anthropic managed and Google managed), and Microsoft Foundry. Before version 1.0, minor releases may include breaking changes.

Earlier updates

Dec 16, 2026
Dec 15, 2026
All updates