BetaSep 15, 2026

Salesforce in Claude is now available in beta

A plugin built with Salesforce brings a seller's accounts, opportunities, and pipeline into Claude.

Product
Claude
Feature
Plugins
Department
Sales
Share
Salesforce in Claude selected in the plugin list, beside a pipeline review by stage

Salesforce in Claude is now available in beta. It's a plugin built with Salesforce that brings a seller's accounts, opportunities, and pipeline into Claude under their existing Salesforce permissions.

Its 37 skills cover the daily work: account research, call prep, deal reviews, pipeline dashboards, and CRM updates, and by default, Claude asks the seller to approve each change before it's written.

The beta is on all paid plans, for organizations Salesforce approves through its beta sign-up. Admins connect Salesforce once for the organization and choose which groups get the plugin.

Earlier updates

Sep 14, 2026
Sep 11, 2026
Sep 10, 2026
Sep 9, 2026
Sep 8, 2026
All updates