Salesforce in Claude is now generally available

Salesforce in Claude is now generally available on Team and Enterprise plans, with new skills for Marketing, Revenue Cloud, and B2B Commerce.

Product
Claude
Feature
Plugins
Department
Sales
Account type
TeamEnterprise
Related links
Share

Salesforce in Claude is now generally available, and it adds skills for Marketing, Revenue Cloud, and B2B Commerce to the sales skills built by Salesforce. You can research accounts, get ready for calls, check your pipeline, and update Salesforce from Claude.

It's available on Team and Enterprise plans. Your admin connects Salesforce for your organization, and then you add the plugin from Customize > Plugins and sign in with your own Salesforce account. The plugin works within your existing Salesforce permissions.

Earlier updates

Dec 15, 2026
Dec 14, 2026
All updates