BetaDec 18, 2026

Saved logins for Claude's browser tasks

You can now save a login once, and on later visits Claude's cloud browser can sign in to that site for you.

Product
Claude
Account type
Individual
Related links
Share
A chat request to reorder from a site, then a card asking to let Claude sign in with a saved login

You can now save a login so Claude can sign in for you next time. The browser enters your password, and password fields are hidden from Claude.

To start, select Save for next time when you sign in to a site during a browser task.

By default, saved passwords are locked with your passkey, and you approve each sign-in. You can also set a login to Always allow, so Claude can sign in without asking in most cases. For those logins, Anthropic holds the encryption key and can open the password. Some logins can't be saved, including many banks and single sign-on providers.

Saved logins are in beta and rolling out gradually on Pro, Max, and Ultra plans in the US. They work in the cloud browser (beta) on web, Mac, and iOS, in Claude and Claude Duet. Learn more in the Help Center.

Earlier updates

Dec 18, 2026
Dec 17, 2026
All updates