BetaOct 7, 2026

The Python and TypeScript SDKs now run the tool loop for browser and computer use

The Python and TypeScript SDKs now run the tool loop, your URL and file policies, and your approval callback. In beta.

Department
Engineering
Account type
API
Share

If you build on the browser use tool or the computer use tool, the Python and TypeScript SDKs have a class for each, in beta. Subclass it, then add one method per tool that drives your own browser or desktop automation.

You write only the part that's specific to your setup. The SDK runs the tool loop, applies the URL and file policies you set for the browser, and calls your approval callback.

Earlier updates

Oct 7, 2026
Oct 6, 2026
Oct 5, 2026
Oct 2, 2026
Oct 1, 2026
All updates