Dec 18, 2026

You can now enter PINs and API keys in a secure form

During a browser task, you can now enter PINs and API keys in a secure form instead of the chat.

Product
Claude
Related links
Share
An API key card with Dismiss and Enter API key buttons above a reply box, on sage green

When you use the built-in browser in Claude Cowork, Claude in Chrome, or the cloud browser, you can now type PINs and API keys into a secure form, rather than pasting them into your chat. Once you've typed them in the form, the browser fills them in on the page.

Entering PINs and API keys in the secure form is rolling out on Pro, Max, and Ultra plans, and on eligible Team and Enterprise plans. Team and Enterprise plans don't include the cloud browser.

Earlier updates

Dec 18, 2026
Dec 17, 2026
All updates