Dec 16, 2026

Security center now covers Claude for Microsoft 365

Claude Enterprise admins can now review the security controls for Claude in Excel, Word, PowerPoint, and Outlook in the security center.

Product
Claude
Account type
Enterprise
Share

The security center in Claude Enterprise now shows the security controls for Claude in Excel, Word, PowerPoint, and Outlook, so you can review those Claude for Microsoft 365 controls alongside your organization's other Claude settings. It compares your organization's Claude settings with Anthropic's recommended configuration.

Go to Organization settings > Security posture to see the Claude for Microsoft 365 controls. They cover who has access to Claude for Microsoft 365, whether Claude can work across Office apps, code execution, and Microsoft Purview sensitivity labels.

Earlier updates

Dec 16, 2026
Dec 15, 2026
All updates