Security Center is now generally available

Security Center is now generally available, so Claude Enterprise Owners and members they choose can review chat, Cowork, and Claude Code security settings.

Product
Claude
Account type
Enterprise
Share
Organization settings page showing user inventory and 13 of 16 security controls passed

Security Center is now generally available on Claude Enterprise, so you can see where your organization's security settings stand on one page.

Each control shows its current value and, where one configuration is clearly better, a recommended value. If a control fails, you can see why it matters and where to change it.

Security Center is guidance based on Anthropic's configuration best practices, not a certification or a guarantee of compliance with any law or standard. It's off by default for HIPAA-ready organizations.

Owners, the Primary Owner, and members whose custom role includes Security posture access can open it in Organization settings > Security posture on the web.

Earlier updates

Dec 8, 2026
Dec 7, 2026
Dec 4, 2026
Dec 3, 2026
All updates