Block files and email by sensitivity label, now generally available

Sensitivity label blocking is now generally available, so Claude won't read content with the Microsoft Purview labels your organization blocks in the Microsoft 365 connector or Claude for Word, Excel, PowerPoint, and Outlook, on a best-effort basis.

Product
Claude
Account type
Enterprise
Related links
Share

Sensitivity label blocking is now generally available on the Enterprise plan. Your organization picks the Microsoft Purview sensitivity labels to block, and Claude won't read files and email with those labels in the Microsoft 365 connector, or in Claude for Word, Excel, PowerPoint, and Outlook when members sign in with an account in your Claude organization.

Label blocking is a best-effort filter that depends on the labels Microsoft reports. Not all files or surfaces are covered, so this setting shouldn't replace your organization's own access controls.

It's off by default. An Owner turns it on under Organization settings > Data and privacy > Blocked sensitivity labels, and it applies to everyone who uses the connector with an account from your Microsoft tenant, including people outside your Claude organization. It isn't available to some organizations, including those that have enabled HIPAA. The Help Center article covers setup, what isn't checked, and who can't use it.

Earlier updates

Dec 2, 2026
Dec 1, 2026
All updates