You can now share plugins

On Team and Enterprise plans, you can now share a plugin with specific colleagues the way you share skills, or with groups on Enterprise plans once an admin allows it.

Product
Claude
Feature
Plugins
Account type
TeamEnterprise
Related links
Share
Claude Plugins page listing two plugins under Shared with you, shared by Theo and Mila

You can now share a plugin with specific people in your organization, the same way you share skills, when it's one you uploaded or created. Plugin sharing is generally available on Team and Enterprise plans in Claude apps, and Enterprise can also share with groups once an admin turns that on.

Sharing with people follows your skill sharing setting, so turning skill sharing on also turns on plugin sharing with people. Skill sharing is off by default for organizations with HIPAA readiness or other regulated configurations.

Earlier updates

Sep 2, 2026
Sep 1, 2026
Aug 28, 2026
Aug 27, 2026
All updates