BetaAug 13, 2026

Share skills with groups

Claude Enterprise organizations can now share skills with a whole group, once an admin turns on group sharing for skills and allows sharing with that group.

Product
Claude
Department
IT and admins
Account type
Enterprise
Share
Share dialog listing Mila as owner and the Store Operations group with Can view access

You can now share a skill with a whole group on Claude Enterprise, in beta. You could already share projects with groups.

The groups you can share with are the ones your organization already uses, and access follows each group's membership as it changes. Only direct members count, so nested groups from your identity provider are ignored.

By default, groups are visible only to admins. To change that, an admin opens a group in Organization settings > Groups and chooses who can discover it, share with it, and see its members. To allow skill sharing with groups, an admin also turns on Share with groups in Organization settings > Plugins & skills. If your organization uses custom roles, a member's role also needs to allow it.

Earlier updates

Aug 13, 2026
Aug 12, 2026
Aug 11, 2026
Aug 10, 2026
Aug 7, 2026
Aug 6, 2026
All updates