BetaNov 13, 2026

Share project threads by link

In beta, you can share a thread from a personal project by link, and signed-in viewers can read it.

Feature
Projects
Share

You can now share a thread from a personal project by link. Sharing is in beta on Pro and Max plans.

A thread stays private until you share it. Anyone who opens the link must be signed in, and they can only read the thread. Viewers can't see attachments.

Earlier updates

Nov 13, 2026
Nov 12, 2026
Nov 10, 2026
All updates