BetaDec 16, 2026

Sign in to plugins with your Claude account

Now in beta: sign up for or sign in to supported plugins with your Claude account, so you have one less login to manage.

Feature
Plugins
Account type
IndividualTeam
Share

You can now sign up for or sign in to supported plugins with your Claude account, so you can add a plugin without creating a separate login.

Signing in with Claude is in beta on Free, Pro, Max, Ultra, and Team plans, and it's for account creation and login only. Developers can add Claude as a sign-in option to their plugin, app, or website by creating an app in the Claude Console and following the steps in the docs.

Earlier updates

Dec 16, 2026
Dec 15, 2026
All updates