BetaNov 5, 2026

Sign a member out of Claude by API

A new Admin API endpoint ends a member's sessions and trusted devices without removing them from your organization. In beta.

Product
Claude
Account type
Enterprise
Share
Admin API code card: a curl POST to a member's sign_out endpoint with the beta header

You can now sign a member of your Claude Enterprise organization out of Claude with one Admin API call.

If a laptop goes missing or an account looks wrong, POST /v1/organizations/users/{user_id}/sign_out ends their sign-in sessions and trusted devices on every browser and device, along with their OAuth tokens for your organization.

The member stays in the organization and can sign in again right away. The call doesn't end API keys, cloud sessions already running, or scheduled routines, so check those separately. The endpoint is in beta and needs the admin-user-sign-out-2026-10-08 header.

Earlier updates

Nov 5, 2026
Nov 4, 2026
Nov 3, 2026

Plugins auto-connect at Claude login

In beta, plugins an admin sets up now connect automatically on eligible plans when members with a matching email log in to Claude, if the plugin's MCP server accepts Claude as a trusted issuer, with no sign-in page or re-authorizing.

Nov 2, 2026
All updates