BetaAug 6, 2026

Scan skills and plugins for malicious content on Enterprise plans

Enterprise plans can automatically check third-party skills and plugins for malicious content on upload or edit.

Product
Claude
Department
Security
Account type
Enterprise
Related links
Share
Skill page under Customize with a security scan caution, the Claude sidebar panel behind it

Enterprise plans can now scan third-party skills and plugins for malicious content automatically when someone uploads or edits them, before they can run in your organization. It's one layer of protection, so still install only from sources you trust.

Scanning is in beta and off by default, in Claude, Claude Cowork, and Enterprise plugin marketplaces.

Earlier updates

Aug 6, 2026
Aug 5, 2026
Aug 3, 2026
Jul 28, 2026
Jul 24, 2026
All updates