Skills from MCP servers are now generally available

Skills that MCP servers deliver alongside their tools are now generally available, on by default for Pro, Max, and Ultra plans.

Feature
Plugins
Department
Engineering
Related links
Share

Skills over MCP is out of beta. When you connect an MCP server, it can give Claude skills, the instructions for doing a task well, alongside its tools. The feature is on for Pro, Max, and Ultra plans with no switch to set.

On Team and Enterprise plans, it's off by default, and your organization can turn it on. On January 21, 2027, it turns on by default for eligible Team and Enterprise members. Admins can keep it off by changing two settings before then.

Earlier updates

Dec 17, 2026

Dictate with quick write

Quick write, now rolling out in beta, lets you dictate with Claude in other apps on macOS, Windows, and Linux (X11), and what you say is typed where your cursor is.

A dictation bar listening below an email draft, with typed words ending at a blue text cursor
All updates