BetaSep 10, 2026

Smart reports are now available in beta

Smart reports show the work getting done with Claude, what it costs, and where sessions run into friction.

Department
IT and admins
Account type
Enterprise
Share
Smart Reports picked in the Analytics sidebar, listing two reports marked Ready

Smart reports are now available in beta, covering the work getting done with Claude, what it costs, where sessions run into friction, and which repeated patterns are worth packaging as shared skills.

An admin picks a team, a time range of up to 28 days, the products to include (chat, Claude Code, or Cowork) and any questions to answer, and the report arrives in a few hours. Reports are for understanding adoption. They aren't designed and should not be used for evaluating individual performance or making employment decisions.

Smart reports are in beta on Enterprise plans and off until an Owner turns them on. During the beta, each organization can run up to 10 reports a month at no charge. They aren't currently available with customer-managed encryption keys, HIPAA configurations, or Access Transparency, or for Claude Code in organizations with zero data retention.

Earlier updates

Sep 10, 2026
Sep 9, 2026
Sep 8, 2026
Sep 4, 2026
Sep 3, 2026
Sep 2, 2026
All updates