Smart reports show what a team gets done with Claude and what it costs

Now generally available for Claude Enterprise. Reports group a team's work into workstreams, with spend, deliverables, and points of friction.

Department
IT and admins
Account type
Enterprise
Share
Smart reports show what a team gets done with Claude and what it costs

Smart reports are now generally available for Claude Enterprise. Pick a team, a date range, and the products to include, and Claude reads a sample of the team's transcripts and groups the work into workstreams, with the spend for each, the deliverables produced, and the most common points of friction.

One list of recommendations names recurring workflows to turn into skills and rules to add to your code repository.

Reports are off by default, and each organization can run up to 10 a month at no charge. They help you understand adoption and plan investment, and aren't for evaluating individual performance or making employment decisions.

They aren't currently available with customer-managed encryption keys, a HIPAA configuration, or a hybrid deployment. If your organization has zero data retention for Claude Code, reports can cover chat and Cowork, but not Claude Code.

Earlier updates

Oct 28, 2026
Oct 27, 2026
Oct 26, 2026
Oct 23, 2026
All updates