BetaDec 17, 2026

Smart Reports MCP is now available in beta

Smart Reports MCP lets Claude Enterprise admins ask Claude in a chat how their organization uses Claude.

Product
Claude
Account type
Enterprise
Related links
Share

Admins on Claude Enterprise can now ask Claude in a regular chat how their organization uses it, and compare the answers with data from their own connectors, like a CRM.

To start, an Owner turns on Smart Reports MCP under Organization settings > Organization > Capabilities > Analytics, and then each person who wants to use it turns it on under their own Settings > Capabilities. After you turn it on, it can take a few days for your organization's usage data to show.

Smart Reports MCP is in beta for eligible Claude Enterprise organizations and is off by default. Owners, admins, and custom roles with Analytics access can use it.

Earlier updates

Dec 17, 2026

Dictate with quick write

Quick write, now rolling out in beta, lets you dictate with Claude in other apps on macOS, Windows, and Linux (X11), and what you say is typed where your cursor is.

A dictation bar listening below an email draft, with typed words ending at a blue text cursor
Dec 16, 2026
All updates