DeprecatedJun 15, 2026

Claude Sonnet 4 and Claude Opus 4 are now retired

Requests to Claude Sonnet 4 and Claude Opus 4 on the Claude API now return an error.

Department
Engineering
Account type
API
Share

Claude Sonnet 4 (claude-sonnet-4-20250514) and Claude Opus 4 (claude-opus-4-20250514) are now retired, and all requests to them on the Claude API return an error. Any application still calling them needs a different model ID.

We recommend Claude Sonnet 4.6 and Claude Opus 4.8. Researchers can ask for continued access through the External Researcher Access Program.

Earlier updates

Jun 12, 2026
Jun 11, 2026
Jun 9, 2026
Jun 8, 2026
Jun 2, 2026
All updates