Cache reads on Claude Sonnet 5.5 now cost $0.10 per million tokens, down from $0.20. Long agent conversations read from the cache on every turn, so Sonnet 5.5 runs around 20% cheaper on most agentic work.
Cache reads on Claude Sonnet 5.5 now cost half as much
Prompt cache reads drop from $0.20 to $0.10 per million tokens, so Claude Sonnet 5.5 runs about 20% cheaper on most agentic work.
Earlier updates
The Python and TypeScript SDKs now run the tool loop for browser and computer use
The Python and TypeScript SDKs now run the tool loop, your URL and file policies, and your approval callback. In beta.
Claude Haiku 5.5
Our cheapest, fastest, and most capable small model costs around 75% less to run than Claude Haiku 4.5.
Claude Startups expands member benefits
Claude Startups members can now get a free year of the Claude Team plan, API credit, partner offers, and office hours.
The Cyber Verification Program now has three access tiers
Security teams can apply for Defense, Red Team, or Specialized Access, each with our most capable models.
Claude now works inside Google Docs, Sheets, and Slides
The Claude for Google Workspace add-on is now in public beta on paid plans, with connectors to edit files from Claude.

HIPAA coverage for local Claude Code and Claude Cowork
Claude Code and Claude Cowork running locally can now be covered under Anthropic's business associate agreement on HIPAA-ready Enterprise plans, on request.
Claude for Intune is now available
Organizations that manage iPhones and iPads with Microsoft Intune can now give employees a managed Claude app on both company and personal devices.
Claude Tag now works in group DMs
You can now add Claude to a Slack group DM and share a task with a few people without creating a channel.
