Manage spend limits through the Claude Enterprise Admin API

Spend limits in the Claude Enterprise Admin API are now generally available, so admins can set member limits and approve or deny requests for more.

Product
Claude
Account type
Enterprise
Related links
Share

Claude Enterprise admins can manage member spend limits and approve or deny requests for higher limits through the Admin API, so they can connect their own approval tools. These features were previously in public beta and are now generally available.

For each member, admins can read the effective limit, where that limit comes from, and spend so far this month. They can also set or clear a per-user override and approve or deny increase requests.

The API is available to Claude Enterprise organizations. The Primary Owner creates an Admin API key with the spend limits scopes.

Earlier updates

Jun 18, 2026
Jun 17, 2026
Jun 15, 2026
Jun 12, 2026
Jun 11, 2026
All updates