SSH sessions in Claude Desktop are now generally available

SSH sessions in Claude Desktop's Code tab are now generally available, so you can run Claude Code on a remote machine you manage.

Surface
Desktop
Department
Engineering
Related links
Share

SSH sessions in the Code tab of Claude Desktop are now generally available. An SSH session runs Claude Code on a remote machine you manage.

To start, open the environment selector under the prompt box and select Add SSH connection (it may be under Other machines). Then pick a folder on the remote machine.

SSH sessions are available on Pro, Max, Ultra, Team, and Enterprise plans, and the remote machine can run Linux, macOS, or Windows.

Claude Code signs in and runs commands on the remote machine as you, so SSH sessions are meant for machines you trust. See the docs for more details.

Earlier updates

Dec 15, 2026
Dec 14, 2026
Dec 13, 2026
All updates