Dec 11, 2026

Claude status page uptime now measured by successful requests

Uptime on the Claude status page is now calculated from the share of requests that succeed, reported separately for each Claude API model class, claude.ai, and Claude Code.

Related links
Share
Claude status page with its logo and Nov 11 – Dec 11 range: Opus-class 99.97%, Fable-class 99.8% with two amber days

We're rolling out a new way to display how uptime is measured on the Claude status page. Uptime is now calculated from the share of requests that succeed in each five-minute window, instead of from posted incidents.

It's reported separately for each Claude API model class, claude.ai, and Claude Code. Server errors count as failures, including 529. Client errors (4xx) are excluded, including 429.

Incident-based uptime is still available on the page, and you can download the daily ranges and monthly numbers. Customer service level agreements (SLAs) don't change.

Earlier updates

Dec 10, 2026
Dec 9, 2026
All updates