Dec 21, 2026

Structured outputs change on Claude Opus 5.6 and Claude Sonnet 5.6

Structured outputs no longer guarantee a schema match on Claude Opus 5.6 and Claude Sonnet 5.6, so update your app before you switch models.

Department
Engineering
Account type
API
Related links
Share
Python code that checks for the new stop reason and raises an error on a schema mismatch

Claude Opus 5.6 and Claude Sonnet 5.6 use Structured Outputs v2, a breaking change: the API no longer guarantees that a response matches your schema. This applies to JSON outputs and strict tool use.

If a response can't match, it ends with a new stop reason, schema_enforcement_failed. On Amazon Bedrock, you get a 400 error instead for now, so apps need to handle both.

Earlier updates

Dec 21, 2026
Dec 19, 2026

Also shipped this week: December 14–18

Developers can now use the keyboard to select text and open links in Claude Code's fullscreen mode and bring back older messages in VS Code, and admins can set up company sign-in for Claude Code through their LLM gateway.

Dec 18, 2026
All updates