DeprecatedNov 3, 2026

Suspend session deletion ends December 17

Suspend session deletion in Claude Desktop on third-party clouds stops working on December 17. To keep the idle sessions it kept, set all three retention periods to 3,650 days first.

Product
Claude
Surface
Desktop
Department
IT and admins
Related links
Share

If you're an admin of Claude Desktop on a third-party cloud and use Suspend session deletion (sessionRetentionHold), act before 12 pm PT on December 17, 2026, or the idle sessions it kept are deleted for good. From then, version 4.16336.0 and later ignore the setting, and your retention periods apply.

Chats are deleted with their files, Cowork tasks with their uploads and outputs, and Code sessions with their conversation. Uncommitted work in a chosen folder, projects, and memory stay. Users see no warning in the app.

To keep the sessions, update your configuration in this order:

  1. Set chatSessionRetentionDays, coworkSessionRetentionDays, and codeSessionRetentionDays to 3,650 days in the configuration that sets them, and in each per-group policy that sets any of them.
  2. Once devices have the new periods, remove sessionRetentionHold.

Earlier updates

Nov 2, 2026
Oct 30, 2026
Oct 29, 2026
All updates