BetaOct 26, 2026

Claude Tag analytics show which skills get used

A new Skills view shows how often Claude runs each attached skill in Slack channels, so you can see which skills are earning their place in your spend.

Surface
Slack
Department
IT and admins
Account type
TeamEnterprise
Share
Claude Tag analytics Skills view: Skill health table with runs and Active, Rarely used, Unused

Claude Tag analytics shows how often Claude runs each skill attached in your Slack channels, and which ones go unused, so you can now see which skills are earning their place in your spend and take off the ones that aren't. Use and spend now sit side by side.

You'll find the Skills view in Analytics, or through the Usage links in admin settings. Anyone who can view your organization's Analytics dashboard can open it, and it refreshes once a day.

Earlier updates

Oct 26, 2026
Oct 23, 2026
Oct 22, 2026
All updates