BetaDec 11, 2026

Tags on chats and sessions are now in beta

Claude Enterprise users can now tag a chat, Claude Code session, or Cowork task with a cost code, in beta.

Share
Claude's message box with its + menu open on Tags, and a Cost code list with CC-1042 highlighted

You can now tag a chat, a Claude Code session, or a Cowork task with a cost code such as CC-1042, and admins can see the spend for that work by tag.

To add a tag, choose + > Tags in the message box or type /tags, then pick a value. Until now, only projects could take tags.

The beta is available to eligible organizations on Claude Enterprise.

Tagging chats and sessions is off by default until an Owner opens a tag in Organization settings > Organization > Tags and sets Chats and sessions to Optional. Admins find the results on the Spend by tag page.

Earlier updates

Dec 10, 2026
Dec 9, 2026
All updates