Aug 27, 2026

10,000 free or discounted Claude seats for scientists

The new Claude Team plan for scientists gives verified labs free Standard seats and $15 Premium seats for a year.

Product
Claude
Account type
Team
Related links
Share

If you run a lab, you can now put Claude in front of your whole team on a new plan for scientists. We're opening 10,000 seats for one year: Standard seats are free, and Premium seats with 5x usage limits cost $15 per month.

To qualify, you must be a principal investigator or equivalent at an academic or nonprofit research institution. Once you're verified, you can add the researchers in your lab.

Earlier updates

Aug 27, 2026
Aug 26, 2026
Aug 25, 2026
All updates