Jul 16, 2026

Team plans start at two seats

You can now buy a new Team plan with as few as two seats, down from five, so a small team can get a business plan.

Product
Claude
Account type
Team
Share
Team checkout saying Team plans have a minimum of 2 seats, with 2 Standard seats ordered

New Team plans now have a two-seat minimum, so a small team can sign up without paying for five seats. The new minimum applies when you buy a Team plan on claude.ai, in the locations where the Team plan is available.

To start, go to claude.ai/upgrade from a Free, Pro, or Max account on your work email, or sign up at claude.ai/login with your work email and choose the Team plan.

Earlier updates

Jul 16, 2026
Jul 14, 2026
Jul 10, 2026
Jul 9, 2026
Jul 8, 2026
All updates