Dec 21, 2026

Thinking summaries no longer stream on Claude Opus 5.6 and Claude Sonnet 5.6

On Claude Opus 5.6 and Claude Sonnet 5.6, each summary of Claude's thinking now arrives all at once.

Department
Engineering
Account type
API
Related links
Share
Streaming Messages API call, with a comment that each thinking summary arrives all at once

Thinking summaries are no longer streamed on Claude Opus 5.6 and Claude Sonnet 5.6. Each summary arrives when its thinking block finishes, and response text still streams.

If your app streams thinking to show progress, you can show a streamed token count (beta) instead. Earlier models don't change.

Earlier updates

Dec 21, 2026
Dec 19, 2026

Also shipped this week: December 14–18

Developers can now use the keyboard to select text and open links in Claude Code's fullscreen mode and bring back older messages in VS Code, and admins can set up company sign-in for Claude Code through their LLM gateway.

Dec 18, 2026
All updates