See how many output tokens went to thinking

Messages API responses now break thinking tokens out of the output tokens you are billed for.

Department
Engineering
Account type
API
Related links
Share

Messages API responses include usage.output_tokens_details.thinking_tokens, which tells you how many of the billed output tokens were thinking tokens. You can see what thinking costs on real traffic and tune your budget from that.

When you stream, the breakdown arrives only on the final message_delta event.

Earlier updates

May 21, 2026
May 19, 2026
May 13, 2026
May 12, 2026
May 11, 2026
All updates