BetaSep 22, 2026

Change a tool's definition mid-conversation and keep your cache

A mid-conversation system message can now carry a tool's full definition.

Department
Engineering
Account type
API
Related links
Share

You can now add a tool, change its schema, or move a server tool to a newer version partway through a conversation without invalidating the prompt cache.

A tool_addition block in a mid-conversation system message can carry the tool's full definition, so a long-running agent keeps the savings from everything already cached.

It's in beta on the Claude API with the inline-tools-2026-09-15 header. With the MCP connector's mcp-client-2026-09-15 header as well, the definition can be an MCP toolset.

Earlier updates

Sep 22, 2026
Sep 18, 2026
Sep 17, 2026
Sep 16, 2026
All updates