BetaJun 25, 2026

Admins can now require a verified device for Remote Control in Claude Code

Team and Enterprise admins can now make members verify a device before they view or steer local Claude Code sessions remotely.

Account type
TeamEnterprise
Share
Organization settings Remote sessions row with Require trusted devices switched on for Code

Admins on Team and Enterprise plans can now require a verified device for Remote Control in Claude Code. An Owner turns on Require trusted devices in Organization settings > Capabilities > Remote sessions. It's in beta.

With Trusted Devices on, members have to verify their device before they can view or steer local Claude Code sessions remotely.

If a member has DISABLE_TELEMETRY or DO_NOT_TRACK set, they'll need to unset it to use Remote Control once your organization requires this.

Earlier updates

Jun 23, 2026
Jun 22, 2026
Jun 18, 2026
Jun 17, 2026
Jun 15, 2026
All updates