Oct 30, 2026

The Max 20x plan is now called Ultra

Max 20x moves to Ultra automatically with no price change. The Max plan includes five times Pro's usage.

Product
Claude
Share
Plan picker with Ultra selected beside Max, each with its Pro usage line

If you're on Max 20x, you move to Ultra automatically, with no price change.

Ultra is $200 a month on the web, includes 10 times the Pro plan's usage every week, and has no five-hour limit for verified accounts. If your account isn't verified yet, a temporary limit applies. Additional usage limits may apply.

The Max plan is $100 a month, with five times Pro's usage every five hours and every week. Both include Claude Code, priority access to new models and features, and monthly API credits.

Earlier updates

Oct 29, 2026
Oct 28, 2026
All updates