Unified Claude on by default on third-party clouds

Unified Claude, combining chat and Claude Cowork, is now on by default in current versions of Claude Desktop through Amazon Bedrock, Google Cloud, and Microsoft Foundry.

Product
Claude
Surface
Desktop
Department
IT and admins
Account type
API
Related links
Share

Unified Claude is now generally available and on by default in current versions of Claude Desktop for organizations that use Amazon Bedrock, Google Cloud, or Microsoft Foundry. You type into one message box without first picking chat or Claude Cowork.

On a device that can run Cowork, the message starts a Cowork session that follows your Cowork settings, and on other devices it starts a chat. Earlier chats and Cowork tasks stay in the sidebar.

For admins, an unset desktopHome now reads as standard, which turns unified Claude on. If your configuration had chat on and Cowork off, your users now get Cowork too.

You can control unified Claude with the Unified Claude switch in the Enterprise Admin Console or with desktopHome through MDM or a bootstrap server. Setting desktopHome to off turns off both chat and Cowork and leaves Claude Code.

If you set chatSessionRetentionDays, set coworkSessionRetentionDays too.

Earlier updates

Nov 10, 2026
Nov 9, 2026
Nov 6, 2026
All updates