BetaOct 8, 2026

Unified Claude is now available in beta

Admins on Team and Enterprise plans can now opt in to the public beta of unified Claude, one place for chat and Cowork.

Product
Claude
Department
IT and admins
Account type
TeamEnterprise
Share

Chat and Cowork are now one place to work in unified Claude, so members no longer choose between them before they start. The beta is available on web, desktop, and mobile for Team and Enterprise organizations.

Every conversation starts as a chat, and when a task needs to run code or work with files, Claude continues the same conversation in an Anthropic-managed cloud environment.

Unified Claude is off by default. An Owner or Primary Owner turns on Chat and Cowork unified (beta) for the whole organization in Organization settings > Capabilities. On Enterprise plans, access can also be set for custom roles in Organization settings > Roles.

The beta isn't yet available to organizations that use HIPAA, customer-managed encryption keys (CMEK), or zero data retention (ZDR).

Earlier updates

Oct 8, 2026
Oct 7, 2026
Oct 6, 2026
All updates