Unified Claude is now generally available

Unified Claude, one experience for chat and Cowork, is now generally available for Claude Enterprise organizations after a public beta.

Product
Claude
Department
IT and admins
Account type
Enterprise
Share
Organization settings Capabilities page with Chat and Cowork unified on by default

Unified Claude, one experience for chat and Cowork, is now generally available for Claude Enterprise organizations on web, desktop, and mobile.

With it on, members don't pick chat or Cowork before starting a task. Every conversation starts as a chat, and when a task needs code or files, Claude continues it in an Anthropic-managed cloud sandbox.

New Enterprise organizations have it on by default. Existing organizations get it on by default on November 16 unless an admin opts out for now with Keep disabled, and an Owner or Primary Owner can turn it on sooner in Organization settings > Capabilities.

Organizations with zero data retention for Claude Code, HIPAA, or customer-managed keys stay on their current setup.

Earlier updates

Oct 23, 2026
Oct 22, 2026
Oct 21, 2026
All updates