Unified Claude default-on for Enterprise

Unified Claude, which brings chat and Claude Cowork together, is now on by default for eligible existing Claude Enterprise organizations.

Product
Claude
Department
IT and admins
Account type
Enterprise
Related links
Share

Unified Claude, generally available since October 23, is now on by default for eligible existing Enterprise organizations whose admins haven't turned it on or off. Members no longer choose between chat and Claude Cowork, on web, desktop, and mobile.

Organizations with HIPAA, customer-managed encryption keys, or zero data retention for Claude Code keep their current experience. Custom roles with unified Claude turned off also don't get it today.

Admins can turn unified Claude off for the organization or a role.

Earlier updates

Nov 13, 2026
Nov 12, 2026
Nov 10, 2026
All updates