Unified Claude is now available on Team plans

Unified Claude, which brings chat and Claude Cowork together in one conversation, is now generally available on Team plans.

Product
Claude
Account type
Team
Share

Unified Claude is now generally available on Team plans. Once it's on, members start conversations as a chat and no longer choose between chat and Claude Cowork.

When a task needs to run code or work with files, Claude continues the same conversation in the cloud and returns the finished work, so a task started on the web can be picked up on desktop or mobile.

Admins can turn on Chat and Cowork unified in Organization settings > Capabilities. The setting turns on by default on December 1, 2026, unless an admin selects Keep disabled before then.

Tasks that run code or work with files can use more of a member's seat allowance than a quick chat. If your organization has turned on usage credits, work beyond that allowance is billed at standard rates, up to any organization-wide spend limit you set in Organization settings > Usage. Per-member limits are also available for some organizations.

Earlier updates

Nov 12, 2026
Nov 10, 2026
All updates