This is for eligible organizations that have set up customer-managed encryption keys (CMEK). What CMEK covers on Claude Enterprise lists the features that are off or changed.
Unified Claude now works with your own encryption keys
Unified Claude now works with customer-managed encryption keys (CMEK).
Earlier updates
Microsoft 365 connector write tools turning on by default
Starting December 9, off-by-default Microsoft 365 write tools will gradually turn on with Always ask where the connector was first added before November 9.
Security Center is now generally available
Security Center is now generally available, so Claude Enterprise Owners and members they choose can review chat, Cowork, and Claude Code security settings.

Async tools now keep Claude working
Your app can now tell Claude a tool is still running and send the result later, so Claude can keep working while it waits.
Centralized management is now generally available
Centralized management is out of beta and now generally available, with support for more than one identity provider per company.
Claude Tag in Slack is now generally available
Claude Tag in Slack is now generally available on Team and Enterprise plans, so people can tag Claude in a channel it's been added to and hand it work.

Intuit QuickBooks in Claude is now available
You can now add Intuit QuickBooks in Claude, a plugin for categorizing transactions, reconciling accounts, and managing bills in QuickBooks.
Updates to our Usage Policy and cyber safeguards for cryptanalysis
We're expanding our cyber safeguards and updating our Usage Policy to prevent new or improved ways to break widely used cryptography.
The Plugins page is now available on Enterprise plans
Enterprise plans now get one Plugins page for everything you add to Claude, with your own plugins listed first.