Claude Enterprise adds US-only inference

Claude Enterprise organizations on usage-based plans can now keep inference in the US with a self-serve setting.

Account type
Enterprise
Share
Admin Data and privacy settings with the US-only inference switch turned on

US-only inference is now generally available, and Claude Enterprise organizations on usage-based plans can turn it on themselves.

With the setting on, inference runs on US servers across every Claude app. The setting doesn't control where data is stored or where connectors process it, and it doesn't apply to the Claude API. While it's on, usage on Claude Opus 4.6, Claude Sonnet 4.6, and later models is billed at 1.1x standard API rates.

US-only inference is off by default, and you turn it on in Organization settings > Data and privacy > US-only inference. If your contract includes US-only terms or you previously opted out of global routing, contact your account team to confirm your settings and pricing before making changes.

Earlier updates

Jun 15, 2026
Jun 12, 2026
Jun 11, 2026
Jun 9, 2026
Jun 8, 2026
Jun 2, 2026
All updates