BetaOct 29, 2026

The Usage and Cost Analytics API is now available in beta

The new API reports token usage and cost for Claude Console and Claude Enterprise through the same endpoints, in beta. The older reports are now legacy.

Account type
EnterpriseAPI
Share
Python code card calling the beta Usage and Cost Analytics API for usage and cost by model

The Usage and Cost Analytics API is now available in beta, reporting token usage and cost for Claude Console and Claude Enterprise organizations through the same endpoints.

Filter and group by model, workspace, API key (Console only), or the user or service account behind each request, and split results into daily, hourly, or per-minute buckets.

Requests need the analytics-usage-cost-2026-08-24 header, and data typically refreshes within 4 hours but can take up to 24. The Usage and Cost API, and the usage and cost report endpoints of the Claude Enterprise Analytics API, are now legacy. All of them remain supported, and the docs show how to migrate.

Earlier updates

Oct 28, 2026
Oct 27, 2026
Oct 26, 2026
All updates