BetaDec 8, 2026

Cowork usage tags are now in beta on third-party clouds

Admins running Claude Desktop on a third-party cloud can now see usage by Cowork project tag, such as client, in beta.

Product
Claude
Surface
Desktop
Department
IT and admins
Related links
Share

If your organization runs Claude Desktop on a third-party cloud, you can now break down usage by tags, such as client, that people fill in on their Cowork projects. Usage tags are in beta.

To start, define your tags with the usageTags key in your Claude Desktop configuration. Your telemetry collector then receives each project's tag values with its usage. You can also set a list of values to pick from and require a tag before someone creates a project.

Earlier updates

Dec 8, 2026
Dec 7, 2026
All updates