
You can now have a voice conversation with Claude in Claude Code on web and desktop. Select Talk to Claude in a session to start. Claude Code keeps the conversation going, doing what you ask and reporting back.
Voice works in cloud and local sessions, and it's in beta on Pro, Max, Ultra, and Team plans.

