BetaJul 23, 2026

Voice mode now runs on Claude Opus and Claude Sonnet and reaches your tools

Pick Claude Opus, Sonnet, or Haiku in voice mode, use connected tools like Gmail and Slack, and speak in more languages.

Product
Claude
Related links
Share
Claude voice mode on a phone using Gmail, beside the Opus, Sonnet and Haiku model picker

Voice mode now runs on Claude Opus and Claude Sonnet as well as Claude Haiku, and you can switch models mid-conversation from the model picker. It starts on the last model you used in text chat.

Voice mode can also reach the tools you've connected, such as Gmail and Slack, and it speaks many more languages, including French, German, Hindi, Indonesian, Italian, Japanese, Korean, Portuguese, and Spanish.

The update is in beta for all chat users on mobile, desktop, and web. The Free plan includes Claude Haiku, one connected tool, and every available language. Paid plans add the other models and all of your connected tools.

Earlier updates

Jul 22, 2026
Jul 21, 2026
Jul 16, 2026
Jul 14, 2026
All updates