Dec 7, 2026

New Look is now available in Claude Code for VS Code

The Claude Code extension for VS Code now has a redesigned chat panel and sessions list, on by default for new installs.

Surface
IDE
Department
Engineering
Related links
Share

You can now switch the Claude Code extension in VS Code to New Look, a redesign of its chat panel and sessions list. To try it, check New Look (claudeCode.newLook) on the User tab of VS Code settings, then reload the window.

New Look works in version 2.1.333 or later of the extension, and it's on by default if you first installed version 2.1.339 or later in desktop VS Code.

Version 2.1.339 also adds New Look features such as commands to jump between your sessions and between your earlier prompts. You can turn it off with the same New Look setting.

Earlier updates

Dec 7, 2026
Dec 4, 2026
Dec 3, 2026
Dec 2, 2026
All updates