Dec 13, 2026

Ask about your VS Code terminal

You can now ask Claude why a build failed in VS Code without copying the terminal output into your prompt.

Surface
IDE
Department
Engineering
Share
Dark VS Code Claude panel on lavender: a build question, a terminal lookup row and Claude's one-line fix

In the VS Code extension, you can now ask Claude about recent commands you ran in the integrated terminal, along with their output, and about which files you have open in tabs. Ask "why did my build fail?" in the chat panel, and you can skip copying the error into the prompt.

In Auto (the default), Plan, or Bypass permissions mode, Claude might not ask before a lookup. In Manual or Accept edits mode, it asks first.

With permission rules, you can have Claude ask for your approval before each lookup in any mode, or turn off access to your recent terminal commands, your open tabs, or both.

Not available in some setups, including third-party providers or with telemetry turned off.

Earlier updates

Dec 12, 2026
Dec 11, 2026
Dec 10, 2026
Dec 9, 2026
All updates