Dec 16, 2026

Web search turns on by default

On January 15, 2027, web search turns on for existing Enterprise organizations that haven't saved a setting for it.

Product
Claude
Department
IT and admins
Account type
Enterprise
Related links
Share
Capabilities settings with the Web search switch on under Data sources, on a sage green background

Web search is on by default for new Enterprise organizations. On January 15, 2027, it also turns on for existing Enterprise organizations that haven't saved a setting for it, and is added to custom roles that can use chat.

Web search lets Claude search the web and read linked pages. Search results count toward usage. Organizations with HIPAA or CMEK, and those on K-12 programs, aren't affected.

To keep it off, select Keep disabled in Organization settings > Capabilities before January 15. Learn more about web search.

Earlier updates

Dec 15, 2026
Dec 14, 2026
All updates