Workbench is now Playground

Playground supports every Messages API parameter and includes templates for features like code execution and web search.

Department
Engineering
Account type
API
Share
Claude Console Playground page showing templates, with Playground selected under Build

Workbench in the Claude Console is now called Playground, and it supports every Messages API parameter, with templates for features like code execution and web search.

You can try a model or an API feature before you write any code, and because each run shows the full SDK request and the API response, what works there carries straight into your code.

Playground doesn't currently save prompt history or evaluate prompts.

Earlier updates

Aug 13, 2026
Aug 12, 2026
Aug 11, 2026
Aug 10, 2026
Aug 7, 2026
All updates