BetaDec 8, 2026

Workload Authorization Grant is now available in beta

Give each agent in Claude Tag its own short-lived credential for your systems, in place of a shared API key.

Share
Code card of a decoded Claude Tag identity token with its agent ID line highlighted

You can now give each agent its own short-lived credential through Workload Authorization Grant (WAG), an open standard built on OAuth, so you can trace each agent across your systems and cut off a single agent without replacing a shared key.

Connect your OAuth authorization server in Claude Tag under Admin settings > Claude Tag > Federated agent access to start.

WAG is in public beta for Claude Tag and in private beta for Claude Managed Agents, where you can request access.

Earlier updates

Dec 8, 2026
Dec 7, 2026
Dec 4, 2026
Dec 3, 2026
All updates