Authenticate to the Claude API without static keys

Workload Identity Federation swaps long-lived API keys for short-lived tokens from your own identity provider.

Account type
API
Share
Console Workload identity federation page showing successful sign-ins from GitHub Actions and Kubernetes

You can now authenticate workloads to the Claude API with short-lived OIDC tokens from the identity provider you already run, so there's no long-lived API key to store, rotate, or leak. AWS IAM, Google Cloud, GitHub Actions, Kubernetes, Microsoft Entra ID, Okta, and SPIFFE all work.

WIF covers all Claude API endpoints, including accessing endpoints through SDKs and Claude Code.

Set up issuers and federation rules in the Claude Console, and the SDKs handle token exchange and refresh for you.

Earlier updates

Apr 30, 2026
Apr 28, 2026
Apr 23, 2026