Dec 14, 2026

Your library is now available

Your library now keeps chats and artifacts together on Free, Pro, Max, and Ultra plans, on the web and Claude Desktop.

Product
Claude
Feature
Artifacts
Account type
Individual
Related links
Share
Claude sidebar with the Your library row highlighted between Projects and Scheduled, on lavender

The sidebar's Artifacts row is now Your library, so you can get back to older chats and your artifacts from one place. To get started, open Your library in the sidebar. Your existing chats and artifacts are all still there.

Your library is available on Free, Pro, Max, and Ultra plans on the web and Claude Desktop, while Team and Enterprise plans and the mobile apps keep the Artifacts row.

Earlier updates

Dec 13, 2026
Dec 12, 2026
Dec 11, 2026
Dec 10, 2026
All updates